Loading

A multi-search RAG pipeline

Lesson 397 min
Loading

When you have both semantic search (vector embeddings) and lexical search (BM25) working independently, the next step is combining them into a unified search pipeline. This hybrid approach leverages the strengths of both methods to deliver more accurate results.

The user question about INC-2023-Q4-011 runs through semantic and lexical search in parallel, then their results merge.

Building a Unified Interface

Both search implementations share nearly identical APIs - they both have add_document() and search() methods. This consistency makes it straightforward to wrap them in a single Retriever class that coordinates between the two approaches.

VectorIndex and BM25Index each have add_document, which adds a text chunk, and "search", which returns chunks and scores.

The Retriever acts as a coordinator that:

  • Receives a user's question
  • Forwards it to both the VectorIndex and BM25Index
  • Collects results from both systems
  • Merges the results using a ranking algorithm

Diagram of the Retriever: a user question goes to both the VectorIndex and the BM25Index, whose results are merged.

Reciprocal Rank Fusion

The challenge lies in merging results from different search methods. Each system returns results with different scoring mechanisms, so you can't simply combine scores directly. Instead, we use a technique called Reciprocal Rank Fusion (RRF).

VectorIndex and BM25Index result tables for the example below, each with a score column, such as 0.234 and 0.184 at rank 1.

Here's how RRF works with a practical example. Suppose your VectorIndex returns results ranked as: Section 2, Section 7, Section 6. Meanwhile, your BM25Index returns: Section 6, Section 2, Section 7.

The ranked results from VectorIndex and BM25Index combined into one table of each text chunk's rank from both indexes.

To merge these results, you create a combined table showing each text chunk's rank from both systems:

Table of each section's ranks from vector and BM25 with its RRF score, noting a higher score means a more relevant chunk.

The RRF formula calculates a score for each document:

RRF_score(d) = Σ(1 / (k + rank_i(d)))

Where k is a constant (typically 60, though 1 works well for clearer results) and rank_i(d) is the rank of document d in the i-th ranking system.

Reciprocal Rank Fusion formula and a table of three sections' vector and BM25 ranks and score, where higher is more relevant.

For each text chunk, you calculate:

  • Section 2: 1.0/(1+1) + 1.0/(1+2) = 0.833
  • Section 7: 1.0/(1+2) + 1.0/(1+3) = 0.583
  • Section 6: 1.0/(1+3) + 1.0/(1+1) = 0.75

After sorting by score, the final ranking becomes: Section 2 (first), Section 6 (second), Section 7 (third).

Table of each text chunk's rank from vector, rank from BM25, score and final rank, where a higher score is more relevant.

Implementation

The Retriever class implementation is straightforward:

python
class Retriever:
    def __init__(self, *indexes):
        self._indexes = list(indexes)
    
    def add_document(self, document):
        for index in self._indexes:
            index.add_document(document)
    
    def search(self, query_text, k=1, k_rrf=60):
        # Get results from all indexes
        all_results = []
        for idx, results in enumerate(all_results):
            for rank, (doc, _) in enumerate(results):
                # Track document ranks across systems
                # Apply RRF formula
                # Return merged, sorted results

Retriever class in a notebook that raises errors for no indexes, non-string query text, non-positive k and negative k_rrf.

The key insight is that the RRF algorithm creates a unified ranking by considering how well each document performs across all search systems, rather than relying on any single scoring method.

Testing the Hybrid Approach

When testing with a query like "what happened with INC-2023-Q4-011?", the hybrid approach delivers significantly better results than either method alone. Instead of getting unexpected results from pure vector search, you now get the most relevant cybersecurity incident report first, followed by related software engineering content.

Notebook output: Section 10 Cybersecurity Analysis scores about 0.0325, Section 2 about 0.0320, Section 5 about 0.0308.

Extensibility

The beauty of this design is its modularity. Since each search index implements the same interface (add_document() and search()), you can easily add new search methodologies to the system. Whether it's a different embedding model, a specialized domain search, or any other retrieval technique, as long as it follows the established API, it integrates seamlessly into the hybrid pipeline.

Retriever sends the question to VectorIndex, BM25Index and a third box labeled ???Index, then merges the two result sets.

This hybrid search approach represents a significant improvement in retrieval accuracy by combining the semantic understanding of vector search with the precise keyword matching of lexical search, all unified through the mathematically sound RRF ranking algorithm.