Loading
Loading

A typical prompt evaluation workflow follows a systematic approach to objectively measure and improve your prompts. While there are many different ways to assemble these workflows and various open source and paid tools available, understanding the core process helps you start small and scale up as needed.

The five steps of the prompt eval workflow, from drafting a prompt to changing the prompt and repeating, described below.

Step 1: Draft Your Initial Prompt

Start by writing out a basic prompt that you want to improve. For this example, we'll use a simple prompt structure:

python
prompt = f"""
Please answer the user's question:

{question}
"""

The initial prompt draft shown above, with a note that we will not know if it is effective until we evaluate it objectively.

This gives us a baseline to work from. We won't know if it's effective until we evaluate it with some objective methodology.

Step 2: Create an Evaluation Dataset

Your evaluation dataset contains sample inputs that you'll feed into your prompt. Since our prompt only has one input (the user's question), we need a collection of different questions to test with.

The eval workflow at the Create an Eval Dataset step: a "Question" column holding the three questions listed below.

The dataset contains questions that we will merge with our prompt. You can assemble these datasets by hand or generate them using Claude. In real-world evaluations, you might have tens, hundreds, or even thousands of different records, but we'll start with just three questions for this example:

  • What's 2+2?
  • How do I make oatmeal?
  • How far away is the Moon?

Step 3: Feed Through Claude

Take each question from your dataset and merge it with your prompt template to create complete prompts. Then send each one to Claude and collect the responses.

A prompt with a question placeholder, three test questions such as "What's 2+2?", and Claude's replies such as "2 + 2 = 4".

For example, the first question becomes a complete prompt that Claude can respond to. You'll repeat this process for all records in your dataset, getting back responses like "2 + 2 = 4", detailed oatmeal instructions, and information about the Moon's distance.

Step 4: Feed Through a Grader

Now comes the crucial step: objectively scoring Claude's responses. Take each question-answer pair and feed them into a grader that will evaluate the quality of Claude's response.

Grader stage of the eval pipeline highlighted: the three question and answer pairs go into a grader, scored 10, 4 and 9.

The grader assigns scores (typically 1-10) based on response quality:

  • 10 = Perfect answer, no room for improvement
  • 4 = Definitely room for improvement
  • 1 = Poor or incorrect response

In our example, the responses might score 10, 4, and 9 respectively. Average these scores together to get an overall performance metric: 7.66.

All four eval stages, with the grader scoring answers such as "Add hot water to dry oatmeal." and averaging the scores.

Step 5: Change Prompt and Repeat

With your baseline score established, you can now iterate on your prompt. Try adding more specific instructions to guide Claude's responses:

The five-step eval workflow with the last step, "Change Prompt and Repeat", highlighted and the revised prompt shown below.

python
prompt = f"""
Please answer the user's question:

{question}

Answer the question with ample detail
"""

Run this improved prompt through the entire evaluation pipeline again. Compare the scores to see which version performs better.

Prompt Scoring and Iteration

The power of this workflow lies in getting objective measurements for each prompt version. You can compare scores across different iterations and use the version with the best performance, or continue iterating to find even better approaches.

Prompt v1 scored 7.66, and prompt v2, which adds "Answer the question with ample detail", scored 8.7.

In our example:

  • Prompt v1 scored 7.66
  • Prompt v2 scored 8.7

The higher score for v2 suggests that adding "Answer the question with ample detail" improved the prompt's performance across our test cases.

This systematic approach gives you an objective way to measure prompt improvements rather than relying on subjective judgment. You can start with a simple implementation and gradually add more sophisticated evaluation criteria as your needs grow.