Loading
Loading

Now that we have one tool working, it's time to add the remaining two tools to complete our project: add_duration_to_datetime and set_reminder. The good news is that once you have the foundation in place, adding new tools is straightforward.

Three tools needed: get the current date time, add duration to date time, which Claude isn't perfect at, and set a reminder.

Pre-built Functions and Schemas

To save time, the implementations for both additional functions are already provided, along with their JSON schema specifications. You can find these in the earlier code cells:

  • add_duration_to_datetime - Handles date arithmetic for various time units
  • set_reminder - Creates reminders (currently just prints output, but could be extended to integrate with actual reminder systems)

Notebook cell defining add_duration_to_datetime, with branches for units such as "seconds", "days" and "months".

Each function comes with a corresponding JSON schema that defines the expected parameters and their types.

Adding Tools to the Conversation

The first step is to include the new tool schemas in your conversation function. In the run_conversation function, add the additional schemas to the tools array:

python
tools=[
    get_current_datetime_schema,
    add_duration_to_datetime_schema,
    set_reminder_schema
]

The run_conversation cell passing the three schemas above to chat, then looping until the stop reason is not "tool_use".

Wiring Up the Tool Functions

Next, you need to update the run_tool function to handle the new tool names. Add two additional conditional branches:

python
def run_tool(tool_name, tool_input):
    if tool_name == "get_current_datetime":
        return get_current_datetime(**tool_input)
    elif tool_name == "set_reminder":
        return set_reminder(**tool_input)
    elif tool_name == "add_duration_to_datetime":
        return add_duration_to_datetime(**tool_input)
    else:
        raise Exception(f"Unknown tool name: {tool_name}")

Notebook cell with the run_tool function shown above, followed by a run_tools function that collects toolUse parts.

Testing the Complete System

With all tools connected, you can now test complex workflows that require multiple tool calls. For example, asking Claude to "Set a reminder to go to the doctor. The appointment is in 100 days" will trigger a sequence of operations:

  1. Get today's date using get_current_datetime
  2. Add 100 days to that date using add_duration_to_datetime
  3. Create the reminder using set_reminder

Notebook output: Claude plans the steps, then prints the reminder "Go to the doctor appointment" for 2025-07-12T00:00:00.

Claude automatically breaks down the request into logical steps and explains its plan before executing each tool call. The output shows the complete workflow, including the calculated future date and confirmation of the reminder being set.

Key Takeaway

Once you have the foundational tool use infrastructure in place, adding new tools requires just two simple steps: including the schema in your tools array and adding a case to handle the tool name in your routing function. The initial setup might feel complex, but scaling to multiple tools becomes very manageable.