Loading
Loading

Claude can natively run multiple tools at the same time, but some versions don't take advantage of this as much as you might wish. You can greatly increase the chances of Claude making multiple tool calls in a single message by implementing a batch tool.

Claude returns one assistant message with two ToolUse parts, both add_duration: March 12th + 50 days and + 100 days.

When Claude sends back tool use parts in a message, there can be more than one tool request in a single response. For example, if you ask "What is March 12th, 2025 + 50 days? Also, what is March 12th, 2025 + 100 days?", Claude could theoretically send back two separate tool use parts - one for each calculation. These operations are completely parallelizable since they don't depend on each other.

However, Claude doesn't always try to parallelize tool calls as much as you'd expect. Instead of making both calls simultaneously, it often makes them sequentially, which is less efficient.

How the Batch Tool Works

The batch tool is implemented just like any other tool - you need a tool specification and a function to handle when it gets called. The key idea is to create a tool that can invoke multiple other tools simultaneously.

Here's the basic structure of the batch tool specification:

json
{
  "name": "batch_tool",
  "description": "Invoke multiple other tool calls simultaneously",
  "input_schema": {
    "type": "object",
    "properties": {
      "invocations": {
        "type": "array",
        "description": "The tool calls to invoke",
        "items": {
          "type": "object",
          "properties": {
            "name": {
              "type": "string",
              "description": "The name of the tool to invoke"
            },
            "arguments": {
              "type": "string", 
              "description": "The arguments to the tool, encoded as a JSON string"
            }
          },
          "required": ["name", "arguments"]
        }
      }
    },
    "required": ["invocations"]
  }
}

The tool takes a list of invocations, where each invocation contains the name of a tool to call and its arguments (encoded as a JSON string).

Implementation

The batch tool implementation involves two main functions:

The run_batch Function

python
def run_batch(tool_input):
    batch_output = []
    for invocation in tool_input["invocations"]:
        tool_name = invocation["name"]
        args = json.loads(invocation["arguments"])
        
        tool_output = run_tool(tool_name, args)
        batch_output.append({"tool_name": tool_name, "output": tool_output})
    
    return batch_output

This function loops through each invocation, extracts the tool name and arguments, calls the appropriate tool using the existing run_tool function, and collects all the results.

Adding to run_tool

You also need to add a case to your main run_tool function:

python
elif tool_name == "batch_tool":
    return run_batch(tool_input)

Note that unlike other tools, you pass tool_input directly without using the splat operator (**), since the batch tool needs to handle the raw input structure.

Results

When you implement the batch tool and run the same date calculation query, instead of seeing two separate tool calls in the message log, you'll see a single call to the batch tool. This single call contains both date calculations as sub-invocations, effectively parallelizing the operations.

The batch tool is particularly useful when you have multiple independent operations that can be executed simultaneously. By "tricking" Claude into using this pattern, you can significantly improve the efficiency of your tool-calling workflows.