Loading
Loading

When working with Claude, one of the most effective ways to improve your results is to be specific about what you want. Instead of leaving everything up to the model's interpretation, you can provide clear guidelines or steps that direct Claude toward the kind of output you're looking for.

The same short story prompt labeled "Not Great" beside a "Better!" version that adds three numbered guidelines.

Think about it this way: if you ask Claude to "write a short story about a character who discovers a hidden talent," the model could go in countless directions. It might write 200 words or 2,000 words. It could focus on one character or introduce five. The story structure could vary wildly.

But if you add specific guidelines, you can shape the output to match your needs much more closely.

Two Types of Guidelines

There are two main approaches to being specific in your prompts, and you'll often see both used together in professional applications.

The same short story prompt twice, once with a list of qualities the output should have and once with four steps to follow.

Quality Guidelines

The first type focuses on listing qualities that your output should have. These guidelines control attributes like:

  • Length constraints (keep under 1,000 words)
  • Structural requirements (include a clear action that reveals the character's talent)
  • Content specifications (include at least one supporting character)

Process Steps

The second type provides specific steps for the model to follow. This approach makes Claude think through the problem systematically:

  1. Brainstorm 3 talents that would create dramatic tension
  2. Pick the most interesting talent
  3. Outline a pivotal scene that reveals the talent
  4. Brainstorm 3 supporting character types that could increase the impact of this discovery

Quality guidelines control what the output looks like, while process steps control how Claude arrives at that output.

Real-World Testing

Let's look at how this works in practice. Here's a prompt for generating meal plans that incorporates specific guidelines:

Generate a one-day meal plan for an athlete that meets their dietary restrictions.

- Height: {prompt_inputs["height"]}
- Weight: {prompt_inputs["weight"]}
- Goal: {prompt_inputs["goal"]}
- Dietary restrictions: {prompt_inputs["restrictions"]}

Guidelines:
1. Include accurate daily calorie amount
2. Show protein, fat, and carb amounts
3. Specify when to eat each meal
4. Use only foods that fit restrictions
5. List all portion sizes in grams
6. Keep budget-friendly if mentioned

When tested against a baseline prompt without guidelines, this approach improved the evaluation score from 3.92 to 7.86 - more than doubling the quality.

Testing the process steps approach (telling Claude to calculate calories first, then figure out macros, then plan timing, etc.) also showed significant improvement, scoring 7.3.

When to Provide Steps

While quality guidelines work well for most prompts, you should consider adding process steps when you're dealing with:

  • Troubleshooting hard problems
  • Decision making
  • Critical thinking
  • Anytime you want to force Claude to consider a "wider" view

An example prompt asking for a one page decision report on a sales team's 30% drop, with five numbered steps to follow.

For example, if you're asking Claude to analyze why a sales team's numbers dropped 30% last quarter, you might want to provide steps that ensure it considers multiple angles - market conditions, individual performance, organizational changes, and customer feedback - rather than jumping to the first obvious explanation.

The key insight is that being specific helps you get consistent, high-quality results instead of leaving everything to chance. Whether you use quality guidelines, process steps, or both, you're giving Claude a clear framework to work within.