Loading
Loading

When building a RAG pipeline, you'll quickly discover that semantic search alone doesn't always return the best results. Sometimes you need exact keyword matches that semantic search might miss. The solution is to combine semantic search with lexical search using a technique called BM25.

The Problem with Semantic Search Alone

Let's say you're searching for a specific incident ID like "INC-2023-Q4-011" in a document. While this exact term appears multiple times in relevant sections, semantic search might return unrelated sections that seem semantically similar but don't actually contain the specific information you need.

We want the Cybersecurity and Software Engineering sections, but got Cybersecurity and Financial Analysis for this query.

This happens because semantic search focuses on meaning rather than exact text matches. When you need precise keyword matching, you need a different approach.

Hybrid Search Strategy

The solution is to run both semantic and lexical searches in parallel, then merge the results. This gives you the best of both worlds:

The user question about INC-2023-Q4-011 runs through semantic and lexical search in parallel, then their results merge.

  • Semantic search - Finds conceptually related content using embeddings
  • Lexical search - Finds exact keyword matches using classic text search
  • Merged results - Combines both approaches for better overall relevance

How BM25 Works

BM25 (Best Match 25) is a popular algorithm for lexical search in RAG pipelines. Here's how it processes a search query:

BM25 on "a INC-2023-Q4-011": "a" has frequency 5 and low importance, "INC-2023-Q4-011" has frequency 1 and high importance.

The algorithm follows these key steps:

  1. Tokenize the query - Break the user's question into individual terms
  2. Count term frequency - See how often each term appears across all documents
  3. Weight terms by rarity - Terms used less frequently get higher importance scores
  4. Score documents - Find text chunks that contain more instances of the higher-weighted terms

The key insight is that rare terms like "INC-2023-Q4-011" are much more important for search relevance than common words like "a" or "the".

Here's how to set up a BM25 search system:

python
# Create a BM25 store
store = BM25Index()

# Add documents to the store
for chunk in chunks:
    store.add_document({"content": chunk})

# Search the store
results = store.search("What happened with INC-2023-Q4-011?", 3)

The BM25 implementation maintains a similar API to your vector store, with add_document() and search() methods. This consistency makes it easy to use both systems together.

Better Search Results

When you run the same query through BM25 that failed with semantic search alone, you get much better results. The algorithm correctly prioritizes sections that contain the exact incident ID, ranking them higher than sections that might be semantically related but don't contain the specific term you're looking for.

The search results now properly surface the Software Engineering section and Cybersecurity section that actually discuss the incident, rather than returning unrelated content like Financial Analysis.

Next Steps

Now that you have both semantic and lexical search systems working independently, the next step is to merge their results. This hybrid approach will give you the semantic understanding of embeddings combined with the precision of keyword matching, creating a more robust search experience for your RAG pipeline.