Loading
Loading

Download earth.zip from the Downloads section at the end of this lesson, unzip it, and put earth.pdf in the same folder as your code. The PDF is an excerpt from the Wikipedia article Earth, by Wikipedia contributors, shared under CC BY-SA 4.0.

When working with PDFs in Claude, one of the biggest challenges is trust. Users often have to take it on faith that the AI is correctly interpreting the document contents. Claude's citations feature directly addresses this problem by showing exactly where information comes from in your source documents.

Enabling Citations

To enable citations in your PDF processing, you need to add a single parameter to your document configuration:

python
with open("./earth.pdf", "rb") as f:
    file_bytes = f.read()

messages = []

add_user_message(
    messages,
    [
        {
            "document": {
                "format": "pdf",
                "name": "earth",
                "source": {"bytes": file_bytes},
                "citations": {"enabled": True}
            }
        },
        {"text": "How were Earth's atmosphere and oceans formed?"},
    ]
)

response = chat(messages)

The key addition is "citations": {"enabled": True} in the document dictionary. This tells Claude to track where it finds information and include citation data in its response.

Understanding Citation Responses

When citations are enabled, Claude's response structure changes significantly. Instead of just returning text, you get multiple parts:

  • Text parts - The regular response content you're familiar with
  • Citations content parts - New structured data that maps statements back to source locations

The citations content includes detailed information about where Claude found supporting evidence for each statement, including the specific document, page numbers, and even the exact text that influenced its response.

Why Citations Matter

Citations provide several key benefits for PDF-based applications:

  • Verification - Users can check Claude's work by going back to the source
  • Confidence - Knowing where information comes from builds trust in AI responses
  • Transparency - The AI's reasoning process becomes visible and auditable
  • Accuracy - Citations encourage more careful information extraction

This feature is particularly valuable in professional, academic, or research contexts where accuracy and source attribution are critical. Instead of treating Claude as a black box, citations turn it into a transparent research assistant that shows its work.

Downloads

  • Sample PDF (earth.zip)

    Contains earth.pdf, four pages from the Wikipedia article Earth (CC BY-SA 4.0).

    Download