Loading
Loading

Code-based grading adds an extra layer of validation to your prompt evaluations by checking whether the model's output follows the correct format and has valid syntax. This is especially useful when you're asking models to generate code, JSON, or regular expressions.

How Code Grading Works

The code grader evaluates two main criteria:

  • Format compliance - Does the output contain only the requested format (Python, JSON, or regex) without explanations?
  • Valid syntax - Can the output actually be parsed or compiled successfully?

The model grader covers task following: the response should address the user's task and the code should be accurate.

The system uses separate validation functions for each format type. If the code parses successfully, it gets a perfect score of 10. If parsing fails with an error, it gets a score of 0.

Setting Up Validation Functions

You'll need three helper functions to validate different output types:

python
import ast
import json
import re

def validate_json(text):
    try:
        json.loads(text.strip())
        return 10
    except json.JSONDecodeError:
        return 0

def validate_python(text):
    try:
        ast.parse(text.strip())
        return 10
    except SyntaxError:
        return 0

def validate_regex(text):
    try:
        re.compile(text.strip())
        return 10
    except re.error:
        return 0

These functions use Python's built-in parsing capabilities to check syntax validity. The json.loads() function validates JSON, ast.parse() creates a Python abstract syntax tree, and re.compile() validates regular expressions.

Adding Format Information to Test Cases

Your test dataset needs to specify the expected output format for each task. Update your dataset generation prompt to include a format field:

json
{
    "task": "Description of task",
    "format": "python"
}

The format field should contain "json", "python", or "regex" depending on what type of output you expect from that particular task.

Improving Your Prompt

To get better results from the code grader, make your prompt instructions more specific:

* Respond only with Python, JSON, or a plain Regex
* Do not add any comments or commentary or explanation

You can also use a pre-filled assistant message with code blocks and stop sequences to ensure clean output formatting.

Combining Scores

First, pick the validator that matches each test case:

python
def grade_syntax(output, test_case):
    if test_case["format"] == "json":
        return validate_json(output)
    if test_case["format"] == "python":
        return validate_python(output)
    return validate_regex(output)

The final step is merging your model grader score with the syntax grader score. A simple approach is to take the average of both scores inside run_test_case:

python
model_grade = grade_by_model(test_case, output)
model_score = model_grade["score"]
syntax_score = grade_syntax(output, test_case)

score = (model_score + syntax_score) / 2

This gives equal weight to both content quality (from the model grader) and technical correctness (from the code grader). You can adjust this weighting based on what matters more for your specific use case.

Interpreting Results

Once you run your evaluation, you'll get a combined score that reflects both the semantic quality and technical correctness of the generated code. Remember that a single score in isolation doesn't tell you much - the real value comes from comparing scores as you iterate on your prompt design.

Use this baseline score to test prompt improvements and see if your changes actually lead to better, more reliable code generation.