Loading
Loading

Contextual retrieval is a technique that improves RAG pipeline accuracy by solving a fundamental problem: when you split a document into chunks, each chunk loses its connection to the broader document context.

Text chunks, two citing incident INC-2023-Q4-011, and the source document feed a prompt asking Claude to situate the chunk.

The basic idea is simple. After chunking your source document, you ask Claude to add context to each chunk before storing it in your retriever database. This pre-processing step helps "situate" each chunk within the larger document.

How It Works

For each text chunk, you send both the chunk and the original source document to Claude with a prompt like this:

Write a short and succinct snippet of text to situate this chunk within the 
overall source document for the purposes of improving search retrieval of the chunk.

Here is the original source document:
<document>
{source_text}
</document>

Here is the chunk we want to situate within the whole document:
<chunk>
{text_chunk}
</chunk>

Answer only with the succinct context and nothing else.

Claude might generate context like: "This section is from a larger report about a cross-discipline group. It includes mention of INC-2023-04-011, which is also mentioned in the Cybersecurity Analysis section."

Claude's context snippet plus an input chunk headed "Section 1: Software Engineering" merge into one contextualized chunk.

You then combine this generated context with the original chunk text to create a "contextualized chunk" that gets stored in your vector and BM25 indexes.

Handling Large Documents

If your source document is too large to fit in a single prompt, you can provide a reduced set of context instead of the entire document.

Nine chunks of a document, with only chunks 1 to 3 and 7 and 8 given as context for the target chunk 9, described below.

For any given chunk you're contextualizing, include:

  • A few chunks from the start of the document (often containing summaries or abstracts)
  • Chunks immediately preceding the target chunk (providing local context)

This approach gives Claude enough information to generate meaningful context without overwhelming the prompt with the entire document.

Implementation Example

Here's a basic implementation of the contextual retrieval function:

python
def add_context(text_chunk, source_text):
    prompt = f"""
    Write a short and succinct snippet of text to situate this chunk within the 
    overall source document for the purposes of improving search retrieval of the chunk.
    
    Here is the original source document:
    <document>
    {source_text}
    </document>
    
    Here is the chunk we want to situate within the whole document:
    <chunk>
    {text_chunk}
    </chunk>
    
    Answer only with the succinct context and nothing else.
    """
    
    messages = []
    add_user_message(messages, prompt)
    result = chat(messages)
    
    return result["text"] + "\n" + text_chunk

When processing your document chunks, you'd loop through each one and generate contextualized versions:

python
# Add context to each chunk, then add to the retriever
for i, chunk in enumerate(chunks):
    # Build context from start chunks and preceding chunks
    context_parts = []
    context_parts.extend(chunks[:min(num_start_chunks, len(chunks))])
    
    start_idx = max(0, i - num_prev_chunks)
    context_parts.extend(chunks[start_idx:i])
    
    context = "\n".join(context_parts)
    
    contextualized_chunk = add_context(chunk, context)
    retriever.add_document({"content": contextualized_chunk})

Expected Results

The generated context provides valuable information about document structure and relationships. For example, Claude might describe a chunk as "Section 2 of an Annual Interdisciplinary Research Review, detailing software engineering efforts to resolve stability issues in Project Phoenix. It follows the Methodology section and precedes Financial Analysis, forming part of a comprehensive report that covers ten research domains across the organization."

This additional context helps the retrieval system better understand not just what each chunk contains, but how it fits into the larger document structure and relates to other sections. While you might not see dramatic improvements with simple documents, contextual retrieval becomes increasingly valuable as your documents become more complex with intricate cross-references and dependencies between sections.