Loading
Loading

Beyond crafting better prompts, there are two powerful techniques for controlling Claude's output: prefilled assistant messages and stop sequences. These methods give you precise control over how Claude responds and when it stops generating text.

Prefilled Assistant Messages

Message prefilling lets you provide the beginning of Claude's response, which strongly influences the direction of its answer. Instead of letting Claude decide how to start its response, you give it a specific opening that steers the conversation.

User message "Is tea or coffee better at breakfast?" goes to Claude, which returns an assistant message of "???".

Here's how it works: you build your normal list of messages with the user's question, but then add an assistant message at the end containing the start of the response you want. When Claude processes this, it sees the assistant message and thinks "I've already started responding to this question, so I should continue from where I left off."

Claude continues the prefilled text with "it has higher caffeine content which helps with alertness in the morning".

For example, if you ask "Is tea or coffee better at breakfast?" and prefill with "Coffee is better because", Claude will continue from that point and build a response supporting coffee. The key insight is that Claude will pick up exactly where your prefilled text ends - it won't repeat what you've written.

Let's see this in practice:

python
messages = []
add_user_message(messages, "Is coffee or tea better for breakfast?")
add_assistant_message(messages, "Coffee is better because")

chat(messages)

This returns something like "it has more caffeine." Notice that Claude continues directly from your prefilled text, so you'll need to combine both parts to get the complete response: "Coffee is better because it has more caffeine."

You can steer Claude in any direction by changing your prefilled text:

  • "Tea is better because" - pushes toward tea
  • "They are the same because" - creates a neutral response

Stop Sequences

Stop sequences force Claude to end its response immediately when it generates specific text. This is useful when you want to truncate output at a particular point or prevent Claude from continuing past a certain marker.

Diagram of the user message "Count from 1 to 10" sent to Claude with stop sequences set to "5", and the reply "1, 2, 3, 4,".

The concept is straightforward: you provide a list of strings, and as soon as Claude generates any of those strings, it stops and returns whatever it has generated so far. The stop sequence itself is not included in the response.

To use stop sequences, you need to modify your chat function to accept them as a parameter:

python
def chat(messages, system=None, temperature=1.0, stop_sequences=[]):
    params = {
        "modelId": model_id,
        "messages": messages,
        "inferenceConfig": {
            "temperature": temperature,
            "stopSequences": stop_sequences
        },
    }

    if system:
        params["system"] = [{"text": system}]

    response = client.converse(**params)
    return response["output"]["message"]["content"][0]["text"]

Here's a practical example:

python
messages = []
add_user_message(messages, "Count from 1 to 10")

chat(messages, stop_sequences=["5"])

This returns "1, 2, 3, 4," and stops before including the "5". You can specify multiple stop sequences, and Claude will stop at whichever one it encounters first:

python
chat(messages, stop_sequences=["5", "3, 4"])

Stop sequences are particularly useful for:

  • Controlling the length of responses
  • Stopping at natural breakpoints in structured output
  • Preventing Claude from continuing past specific markers or delimiters

Both techniques give you fine-grained control over Claude's behavior, allowing you to shape responses in ways that simple prompting alone cannot achieve.