Loading
Loading

MCP servers can define prompts - pre-written, high-quality instructions that clients can use instead of writing their own prompts from scratch. Think of prompts as carefully crafted templates that give better results than what users might write on their own.

Why Use Prompts?

Let's say you want Claude to reformat a document into markdown. You could just ask "Convert report.pdf to markdown" and it would work fine. But you'd probably get much better results with a thoroughly tested, detailed prompt that covers edge cases and gives specific formatting instructions.

Side by side: the user's one line prompt versus a long server prompt casting Claude as a document conversion specialist.

The idea is simple: as MCP server developers, we can spend time crafting and testing really good prompts, then make them available to anyone using our server. Users get better results without having to become prompt engineering experts themselves.

Defining a Prompt

Prompts use a similar decorator pattern to tools and resources. Here's the basic structure:

python
@mcp.prompt(
    name="format",
    description="Rewrites the contents of the document in Markdown format."
)
def format_document(
    doc_id: str = Field(description="Id of the document to format")
) -> list[base.Message]:
    # Return a list of messages

The function returns a list of messages that can be sent directly to Claude. This lets you build complex prompts with multiple user and assistant messages if needed.

Building the Format Prompt

For our document server, we'll create a prompt that reformats documents into markdown. The prompt needs to:

  • Take a document ID as input
  • Use the read_doc_contents tool to get the document
  • Reformat it with proper markdown syntax
  • Save the changes back to the document

Here's how the implementation looks:

python
def format_document(
    doc_id: str = Field(description="Id of the document to format")
) -> list[base.Message]:
    prompt = f"""
Your goal is to reformat a document to be written with markdown syntax.

The id of the document you need to reformat is:

{doc_id}


Add in headers, bullet points, tables, etc as necessary. Feel free to add in structure.
Use the 'edit_document' tool to edit the document. After the document has been reformatted...
"""
    
    return [
        base.UserMessage(prompt)
    ]

Testing the Prompt

Once you've defined your prompt, you can test it using the MCP Inspector. Navigate to the Prompts tab, select your prompt, and provide the required parameters.

MCP Inspector Prompts tab: the "format" prompt with doc_id set to outlook.pdf, and the generated user message.

The inspector will show you the generated messages that would be sent to Claude. You can verify that parameter interpolation works correctly and that your prompt contains all the necessary instructions.

Key Benefits

  • Quality Control - Server authors can test and refine prompts before users see them
  • Consistency - Everyone gets the same high-quality prompt instead of improvising
  • Specialization - Prompts can be tailored to your server's specific domain and capabilities
  • Reusability - Multiple client applications can use the same well-crafted prompts

Remember to import the base module for message types:

python
from mcp.server.fastmcp.prompts import base

Prompts are particularly valuable when your MCP server has a specific focus area - like document management, data analysis, or code generation. You can provide users with battle-tested prompts that leverage your server's tools effectively.