Loading
Loading

Resources in MCP servers allow you to expose data to clients, similar to GET request handlers in a typical HTTP server. They're perfect for scenarios where you need to fetch information rather than perform actions.

Understanding Resources

Think of resources as read-only endpoints that can return any type of data - strings, JSON, binary files, etc. You set a 'mime_type' to give the client a hint about what kind of data you're returning.

Diagram of an MCP server holding two resources, the direct list_docs and the templated fetch_doc, shown in the code below.

Resources work by exposing data through URIs (essentially addresses). When a client needs data, it sends a ReadResourceRequest with the specific URI, and your server responds with the requested information.

Two Types of Resources

There are two main types of resources you can create:

  • Direct Resources - Have static URIs that don't contain any parameters (like docs://documents)
  • Templated Resources - Include parameters in their URIs (like docs://documents/{doc_id})

Direct Resource, no URI parameters, beside Templated Resource, whose URI parameters the Python SDK passes to your function.

For templated resources, the Python SDK automatically parses parameters from the URI and passes them as keyword arguments to your function. The parameter name in the URI becomes the argument name in your function.

Implementing Resources

Creating resources is straightforward using the @mcp.resource() decorator. Here's how to implement both types:

python
@mcp.resource(
    "docs://documents",
    mime_type="application/json"
)
def list_docs() -> list[str]:
    return list(docs.keys())

@mcp.resource(
    "docs://documents/{doc_id}",
    mime_type="text/plain"
)
def fetch_doc(doc_id: str) -> str:
    if doc_id not in docs:
        raise ValueError(f"Doc with id {doc_id} not found")
    return docs[doc_id]

The MCP Python SDK automatically serializes whatever you return. You don't need to manually convert data to JSON strings - just return the appropriate Python data structure.

Testing Your Resources

You can test resources using the MCP Inspector tool. Start your server with uv run mcp dev mcp_server.py and navigate to the web interface.

MCP Inspector Resources tab: docs://documents resource, the fetch_doc template, and a JSON response listing six documents.

The inspector separates direct resources from templated ones. Direct resources appear in the main "Resources" section, while templated resources show up under "Resource Templates". You can click on any resource to test it and see the exact response structure your server returns.

Practical Use Cases

Resources are ideal for:

  • Providing autocomplete data (like document lists)
  • Fetching file contents or database records
  • Exposing configuration data
  • Serving any read-only information your client needs

The key advantage is that resources allow clients to proactively fetch data without relying on tools or complex interactions. This makes them perfect for features like document mentions, where you want to automatically inject content into prompts based on user references.