Loading
Loading

Building an MCP server becomes much simpler when you use the official MCP Python SDK. Instead of manually writing complex JSON schemas for tools, you can define them with decorators and let the SDK handle the heavy lifting.

Our MCP server's read and update tools connected to four files: document.pdf, spreadsheet.xlsx, report.txt and spec.md.

In this example, we're creating an MCP server that manages document operations. The server will have two main tools: one to read document contents and another to update them. All documents exist in memory as a simple dictionary where keys are document IDs and values are the content strings.

MCP Python SDK Benefits

The MCP project provides official SDKs for building servers and clients across multiple programming languages. Using the Python SDK offers several advantages:

  • Creates MCP servers with minimal boilerplate code
  • Automatically generates JSON schemas from Python function signatures
  • Simplifies tool definition through decorators
  • Handles type validation and error handling

Our MCP server's read and update tools connected to four files: document.pdf, spreadsheet.xlsx, report.txt and spec.md.

Here's how easy it is to define a tool with the SDK. The @mcp.tool decorator, combined with type hints and field descriptions, automatically creates the proper tool schema that Claude can understand and use.

Setting Up the Server

This course uses version 1 of the MCP Python SDK. The import below fails on version 2, which renamed FastMCP. If you set up the project yourself, keep the SDK below version 2:

bash
uv add "mcp[cli]<2"

With pip, the same pin is pip install "mcp[cli]<2".

The basic server setup requires just a few lines:

python
from mcp.server.fastmcp import FastMCP
from pydantic import Field

mcp = FastMCP("DocumentMCP", log_level="ERROR")

docs = {
    "deposition.md": "This deposition covers the testimony of Angela Smith, P.E.",
    "report.pdf": "The report details the state of a 20m condenser tower.",
    "financials.docx": "These financials outline the project's budget and expenditures",
    "outlook.pdf": "This document presents the projected future performance of the system",
    "plan.md": "The plan outlines the steps for the project's implementation.",
    "spec.txt": "These specifications define the technical requirements for the equipment"
}

Implementing the Read Tool

The first tool allows Claude to read document contents by providing a document ID:

python
@mcp.tool(
    name="read_doc_contents",
    description="Read the contents of a document and return it as a string."
)
def read_document(
    doc_id: str = Field(description="Id of the document to read")
):
    if doc_id not in docs:
        raise ValueError(f"Doc with id {doc_id} not found")
    
    return docs[doc_id]

The tool definition includes:

  • A clear name that describes the action
  • A description explaining what the tool does
  • Typed parameters with field descriptions
  • Error handling for invalid document IDs

Implementing the Edit Tool

The second tool performs simple find-and-replace operations on document content:

python
@mcp.tool(
    name="edit_document",
    description="Edit a document by replacing a string in the documents content with a new string."
)
def edit_document(
    doc_id: str = Field(description="Id of the document that will be edited"),
    old_str: str = Field(description="The text to replace. Must match exactly, including whitespace."),
    new_str: str = Field(description="The new text to insert in place of the old text.")
):
    if doc_id not in docs:
        raise ValueError(f"Doc with id {doc_id} not found")
    
    docs[doc_id] = docs[doc_id].replace(old_str, new_str)

This tool takes three parameters: the document ID, the text to find, and the replacement text. The implementation uses Python's built-in string replace() method for simplicity.

Key Implementation Details

When defining tools with the MCP SDK, remember these important points:

  • Import Field from pydantic to add parameter descriptions
  • Use type hints to specify parameter types
  • Include error handling for edge cases
  • Write clear, descriptive tool names and descriptions
  • The MCP Python SDK automatically converts your function signature into the proper JSON schema

The MCP Python SDK dramatically reduces the complexity of creating tools compared to manually writing JSON schemas. What used to require dozens of lines of schema definition now takes just a few lines of decorated Python functions.

The @mcp.tool decorator and its signature-based schema generation come from the MCP Python SDK. The Claude Agent SDK provides a separate @tool decorator for defining custom tools, and it expects an explicit input_schema argument rather than pydantic Field annotations on the function signature. In Python that schema is a dict mapping parameter names to types, like {"latitude": float}, which the Agent SDK converts to JSON Schema for you, or a full JSON Schema dict when you need enums, ranges, optional fields, or nested objects. When you read tool code elsewhere, check which SDK it imports, since the two decorators are easy to confuse.