Loading

Adding MCP servers to Claude Code

Lesson 605 min
Loading

Claude Code has an MCP client built right into it, which means you can connect MCP servers to dramatically expand its functionality. This opens up some really powerful possibilities for customizing your development workflow.

How MCP Integration Works

The Model Context Protocol allows Claude Code to connect to external services through MCP servers. Each server can provide tools, prompts, and resources that extend what Claude can do.

Claude Code's MCP client connects to two MCP servers with tools, prompts and resources, each calling an outside service.

In this example, we'll connect Claude Code to a custom MCP server that provides a document conversion tool. This will let Claude read and convert PDF and Word documents to markdown format.

The MCP client inside Claude Code connects to our MCP server, which holds the document_path_to_markdown tool.

Adding an MCP Server to Claude Code

Setting up an MCP server is straightforward. First, stop any running Claude Code session, then use the MCP add command:

bash
claude mcp add documents uv run main.py

This command takes two arguments:

  • The server name (can be anything you want - "documents" in this case)
  • The command to start your MCP server

After adding the server, restart Claude Code and it will automatically connect to your MCP server.

Testing the Integration

Once connected, Claude can use the tools provided by your MCP server. In our example, we can ask Claude to convert document files to markdown format, and it will automatically use the document conversion tool we created.

Claude Code runs the MCP tool document_path_to_markdown on mcp_docs.docx, returning markdown with a primitives table.

The tool successfully converts the document content, showing how MCP servers can add entirely new capabilities to Claude Code.

There are many existing MCP servers that can enhance your development workflow:

Extending Claude with MCP: a table of six MCP servers and what each one lets Claude do, listed below.

  • sentry-mcp - Automatically discover and fix bugs logged in Sentry
  • playwright-mcp - Gives Claude browser automation capabilities for testing and troubleshooting
  • figma-context-mcp - Exposes Figma designs to Claude
  • mcp-atlassian - Allows Claude to access Confluence and Jira
  • firecrawl-mcp-server - Adds web scraping capabilities to Claude
  • slack-mcp - Allows Claude to post messages or reply to specific threads

Building Your Custom Workflow

The real power comes from combining multiple MCP servers that match your specific development needs. For example, you might set up:

  • A Sentry server to fetch production error details
  • A Jira server to read ticket requirements
  • A Slack server to notify your team when work is complete
  • Custom servers for your specific tools and processes

This flexibility makes Claude Code incredibly adaptable to different development environments and workflows. Take some time to think about which external services and tools you use regularly - there's likely an MCP server that can integrate them with Claude Code.