Loading
Loading

Extended thinking is Claude's advanced feature that gives the model time to reason through complex problems before generating a final response. Think of it as Claude's internal monologue - you can see how it approaches your problem step by step.

Claude chat about closing JSON delimiters, with callouts labeling "User Query", "Thinking / Reasoning" and "Response".

How Extended Thinking Works

When you enable extended thinking, Claude's response includes two parts instead of one:

  • Reasoning Content Part - Claude's internal thinking process
  • Text Part - The final response you actually wanted

With thinking, our server sends "Write a short guide on recursion" and Claude returns reasoning then the final text.

The reasoning content shows you exactly how Claude breaks down your problem, what it considers, and how it arrives at its final answer. This transparency can be incredibly valuable for understanding and debugging complex tasks.

Trade-offs to Consider

Extended thinking comes with clear benefits and costs:

  • Better accuracy on complex tasks
  • Higher cost - you pay for all thinking tokens
  • Increased latency - thinking takes time

The key decision point is simple: use your evaluations. If you've already optimized your prompt but still aren't getting the accuracy you need, that's when extended thinking becomes worth considering.

The Signature System

One important detail you'll notice immediately is the cryptographic signature attached to reasoning content:

Assistant message JSON: inside reasoningText, a highlighted "signature" field sits beside the thinking "text" field.

This signature ensures you can't modify the thinking text. If you want to include Claude's previous reasoning in a follow-up conversation, the signature verifies the content hasn't been tampered with. This prevents potential safety issues from modified reasoning text.

Redacted Content

Sometimes Claude's thinking gets flagged by safety systems. When this happens, you'll receive a redactedContent field instead of readable thinking text:

Assistant message with redactedContent highlighted inside reasoningContent as an encrypted byte string, plus a text part.

The redacted content is encrypted but still functional - you can pass it back to Claude in future conversations without losing context. It's just not readable to you as a developer.

Implementation

On current Claude models, such as Claude Opus 5 and Claude Sonnet 5, thinking runs as adaptive thinking and is on by default: Claude decides how much reasoning each request needs, with no token budget to manage. These models omit the reasoning text unless you ask for it, so set display to summarized to see it:

python
additional_model_fields["thinking"] = {
    "type": "adaptive",
    "display": "summarized"
}

With adaptive thinking on, simple questions often come back quickly while harder ones get more reasoning time. To guide how much Claude thinks, you can combine adaptive thinking with the effort parameter. The effort level acts as soft guidance for Claude's thinking allocation, and it takes the place of the manual token budget you would otherwise manage.

If you've used extended thinking before, note that the manual configuration is being phased out: thinking.type: "enabled" with budget_tokens is deprecated on Claude Opus 4.6 and Claude Sonnet 4.6, and Claude Opus 4.7 and later models, including Claude Opus 5 and Claude Sonnet 5, do not support it and reject such requests with a 400 error. Use thinking.type: "adaptive" with the effort parameter instead.

Models without adaptive thinking

The Claude 4.5 models (Claude Haiku 4.5, Claude Sonnet 4.5, and Claude Opus 4.5) and earlier models do not support adaptive thinking. On those models you enable extended thinking with a manual token budget:

python
additional_model_fields["thinking"] = {
    "type": "enabled",
    "budget_tokens": thinking_budget
}

The thinking_budget controls how many tokens Claude can spend on reasoning. The minimum is 1024 tokens, but you might need more for complex problems. Like everything else with Claude, use your evaluations to find the right budget for your use case.

Here's how the updated chat function looks:

python
def chat(
    messages,
    system=None,
    temperature=1.0,
    stop_sequences=[],
    tools=None,
    tool_choice="auto",
    text_editor=None,
    thinking=False,
    thinking_budget=1024
):

Testing Your Implementation

When building applications that handle extended thinking, you'll want to test both normal reasoning content and redacted content scenarios. There's actually a special test string that forces Claude to return redacted content - useful for making sure your code handles both cases properly.

The most important takeaway about extended thinking is that the decision to use it should always be data-driven. Run your evaluations first, optimize your prompts, and only then consider extended thinking if you need that extra boost in accuracy for complex tasks. That discipline rests on a simple habit: decide what good looks like before you reach for more capability. When you know the accuracy your task needs, you can tell whether extended thinking earns its cost instead of guessing.

Practice: run adaptive thinking yourself

Adaptive thinking is easiest to understand by watching it make decisions. In the code where you have been building the chat function, turn it on:

python
additional_model_fields["thinking"] = {
    "type": "adaptive",
    "display": "summarized"
}

Now send two requests through this same configuration. First ask a quick factual question you already know the answer to. Then ask a genuinely hard one, like a multi-step analysis problem from your own work. If you are working on a model that does not support adaptive thinking, enable thinking with the manual budget_tokens configuration from the section above and run the same two requests.

Check what the thinking did

Setting the flag only proves the request was accepted. These checks tell you what the thinking did:

  1. Confirm thinking engaged. Each response should now contain two parts, the reasoning content and the final text, instead of text alone. The one exception is redacted content, which you saw earlier: a redactedContent field means thinking ran but the text is encrypted.
  2. Read the reasoning content. Check that it genuinely reasons about the question you asked rather than restating it. This is the same transparency you will rely on when debugging complex tasks later.
  3. Compare the two requests. The simple question will usually come back quickly with little reasoning, while the hard one gets noticeably more. That difference is adaptive thinking making the allocation decision for you.
  4. Weigh the cost. You pay for every thinking token, so check whether the harder answer is better than what you get without thinking. Your evaluations are the judge of that, and seeing reasoning text appear is no substitute for them.

The behavior worth keeping from this lesson: whenever you enable extended thinking on a new task, read the reasoning content on a few representative requests and re-run your evaluations before deciding the setting stays.