Loading
Loading

Writing detailed JSON schemas for structured data extraction can be a real pain point when working with AI tools. There's a clever workaround that lets you specify your desired data structure directly in your prompt instead of creating complex schemas.

The Flexible Schema Approach

Instead of writing a detailed schema for every data extraction task, you can create one generic tool called to_json that accepts any object structure. The key is setting the input schema to allow additional properties, then specifying your exact requirements in the prompt itself.

Tool spec for to_json whose input schema sets "json" to type "object" and "additionalProperties" to True, accepting any JSON.

This approach removes a major pain point - constantly writing and managing large JSON schemas. The results won't be quite as good as a dedicated schema, but you'll still get high-quality JSON output with much less setup work.

How It Works

The process is straightforward:

  • Create a single flexible schema that accepts any object structure
  • In your prompt, specify exactly what data structure you want
  • Tell Claude to call the to_json tool with your specified structure
  • Use tool_choice to force Claude to use your tool

Setting Up the Prompt

When writing your prompt, be very explicit about the structure you want. Here's an example of how to structure your request:

Analyze the article below and extract key data. Then call the to_json tool.

<article_text>
{result["text"]}
</article_text>

When you call to_json, pass in the following structure:
{{
    "title": str # title of the article,
    "author": str # author of the article,
    "topics": List[str] # List of topics mentioned in the article
}}

Making the API Call

The API call uses the flexible schema and forces tool usage:

python
flexible_result = chat(messages, tools=[to_json_schema], tool_choice="to_json")

Easy Structure Changes

The real advantage becomes clear when you need to modify your data structure. Instead of rewriting an entire schema, you simply update your prompt. Want to add a field for the number of topics? Just add one line:

python
"num_topics": int # Number of topics mentioned

That's it - no schema modifications needed.

When to Use Each Approach

The flexible schema approach works great for:

  • Rapid prototyping and experimentation
  • Simple data extraction tasks
  • Situations where you frequently change data requirements

Stick with dedicated schemas for:

  • Critical production data extraction tasks
  • Complex nested data structures
  • When you need the highest possible accuracy

The flexible approach gives you about 90% of the quality with 10% of the setup work, making it perfect for most use cases where you need structured data extraction without the schema management overhead.