Loading
Loading

Building a custom prompt evaluation workflow starts with creating a clear goal and generating test data. In this case, we're building a prompt that helps users write AWS-specific code - either Python functions, JSON configurations, or regular expressions - with no extra explanations or formatting.

Setting Up the Goal

The prompt should take a user's task description and return one of three output types:

  • Python code
  • JSON configuration
  • Regular expressions

The key requirement is that responses should contain only the requested code without headers, footers, or explanations.

The goal for the AWS code prompt, beside "Prompt v1", which sets a prompt variable to the f-string template quoted below.

Starting with a simple first version keeps things manageable. The initial prompt template is straightforward: "Please provide a solution to the following task: {task}"

Creating Evaluation Datasets

An evaluation dataset contains input examples that you'll feed into your prompt. Each test case gets combined with your prompt and sent to Claude, letting you see how well the prompt performs across different scenarios.

JSON array of objects each with a "task" key, such as "Create a Python function to extract the AWS account ID from an ARN".

You can create datasets in two ways:

  • Manually write test cases by hand
  • Generate them automatically using Claude

For automatic generation, using a faster model like Haiku makes sense since you're generating multiple test cases.

Generating Test Data with Code

The dataset generation function uses Claude to create realistic test scenarios. Here's the basic structure:

python
def generate_dataset():
    prompt = """
    Generate 3 AWS-related tasks that require Python, JSON, or Regex solutions.
    
    Focus on tasks that can be solved by writing a single Python function, 
    a single JSON object, or tasks that do not require writing much code.
    
    Example output:
    [
        {
            "task": "Description of task"
        },
        ...additional
    ]
    
    Please generate 3 objects.
    """
    
    messages = []
    add_user_message(messages, prompt)
    add_assistant_message(messages, "```json")
    text = chat(messages, stop_sequences=["```"])
    return json.loads(text)

This approach uses the pre-filled assistant message technique with stop sequences to extract clean JSON responses. The assistant message starts with ```json and stops at the closing ```, ensuring you get properly formatted data.

Saving Your Dataset

Once generated, save the dataset to avoid regenerating it constantly:

python
dataset = generate_dataset()
with open("dataset.json", "w") as f:
    json.dump(dataset, f, indent=2)

The generated dataset creates realistic AWS tasks like extracting account IDs from ARNs, writing JSON schemas for EC2 configurations, and creating regex patterns for S3 bucket names. While three test cases work for initial development, production evaluation would need significantly more examples with greater variety.

This foundation gives you a repeatable process for creating evaluation datasets that match your specific use case, setting up the next steps of running evaluations and measuring prompt performance.