Loading

Handling tool use responses

Lesson 247 min
Loading

When Claude decides to use a tool, it returns a special response structure that requires careful handling. Understanding this response format and implementing proper conversation management is crucial for building robust tool-enabled applications.

Tool Choice Configuration

Before diving into responses, it's worth understanding how to control when Claude uses tools. The toolChoice parameter gives you three options:

Three toolChoice settings written as JSON, "auto", "any" and "tool" with a name, paired with the behaviors listed below.

  • auto - Claude decides whether to use a tool (default behavior)
  • any - Claude must use a tool but can choose which one
  • specific tool - Force Claude to use a particular tool by name

The third option is especially useful for testing when you want to ensure Claude calls a specific function.

Multi-Part Message Structure

When Claude wants to use a tool, it returns an assistant message with multiple content parts instead of just text:

Assistant message content list: a "Text" part and a "toolUse" part calling get_current_datetime with date_format %H:%M:%S.

The response contains two parts:

  • Text Part - Human-readable explanation like "I can help you find out the current time. Let me find that information for you"
  • ToolUse Part - Structured data telling you which tool to run and with what arguments

Understanding the ToolUse Part

The ToolUse part contains three key pieces of information:

Example ToolUse part naming the tool "get_current_datetime" with input date_format "%H:%M:%S", plus a toolUseId.

  • toolUseId - A unique identifier you'll need when sending back the tool result
  • name - The exact tool name from your JSON schema that Claude wants to call
  • input - A dictionary of arguments Claude wants to pass to your tool function

Conversation Flow with Tools

Tool usage follows a specific conversation pattern that requires maintaining complete message history:

Our server sends Claude the whole history: user "What time is it?", assistant text and ToolUse part, user ToolResult part.

When you receive a tool use request, you need to:

  1. Extract the tool information from the ToolUse part
  2. Run your actual tool function
  3. Send back a ToolResult message along with the complete conversation history
  4. Include the original user message and the assistant's tool use message in your next request

Updating Helper Functions

To handle multi-part messages properly, you'll need to update your message handling functions. Here's how to make your functions flexible enough to handle both simple text and complex multi-part content:

python
def add_user_message(messages, content):
    if isinstance(content, str):
        user_message = {"role": "user", "content": [{"text": content}]}
    else:
        user_message = {"role": "user", "content": content}
    messages.append(user_message)

def add_assistant_message(messages, content):
    if isinstance(content, str):
        assistant_message = {"role": "assistant", "content": [{"text": content}]}
    else:
        assistant_message = {"role": "assistant", "content": content}
    messages.append(assistant_message)

You'll also want to update your chat function to return both the text and the full parts list:

python
def chat(messages, system=None, temperature=1.0, stop_sequences=[], tools=None):
    # ... existing setup code ...
    
    response = client.converse(**params)
    
    text = response["output"]["message"]["content"][0]["text"]
    parts = response["output"]["message"]["content"]
    
    return text, parts

Checking the Stop Reason

Claude's response also includes a top-level stopReason field. When it equals "tool_use", Claude wants to call a tool rather than just providing a text response — that's your signal to extract the tool information and execute the requested function. The chat() helper above doesn't surface this field yet, so for now you can detect tool use by checking the returned parts list for an entry with a toolUse key. You'll extend chat() to return stopReason directly in a later lesson.

With these patterns in place, you're ready to handle Claude's tool use requests and maintain proper conversation flow throughout multi-turn tool interactions.