Loading
Loading

Computer use in Claude works exactly like regular tool use - it's built on the same foundation you're already familiar with. The key difference is that instead of calling a weather API or database function, Claude is making requests to control a computer interface.

Tool Use Refresher

Before diving into computer use, let's quickly review how standard tool use works. When you want Claude to use a tool, you send a request that includes both a user message and a tool schema. The tool schema describes the additional functionality you want to expose to Claude.

Our server sends Claude the message "What's the weather in San Francisco?" and the get_weather_schema tool schema.

Here's the typical flow:

  1. You send Claude a question along with available tool schemas
  2. Claude analyzes the request and decides it needs to use a tool
  3. Claude responds with a tool use request containing the tool name and required inputs
  4. Your server executes the tool function and returns the result
  5. You send the tool result back to Claude

Our server sends get_weather_schema; Claude replies with a toolUse naming get_weather, and our function returns "Sunny".

For example, if you ask about weather in San Francisco, Claude might call a get_weather function with the location parameter, your server fetches the weather data, and you return the result to Claude.

Our server asks Claude a question with a list of tools, Claude decides to use a tool, we run code and send the result back.

Computer Use: Same Flow, Different Tool

Computer use follows this exact same pattern. The difference is in what the "tool" actually does - instead of fetching weather data, it simulates computer interactions like mouse clicks and keyboard input.

Three messages between our server and Claude for a tool that operates a computer, run in a Docker container with Firefox.

When you enable computer use, you send Claude a special tool schema that gets automatically expanded behind the scenes. What starts as a simple schema on your end becomes a comprehensive interface that tells Claude it can perform actions like:

  • Mouse movements and clicks
  • Keyboard input and key combinations
  • Taking screenshots
  • Scrolling and other interface interactions

Our small computer_20250124 schema expands into a long one with action, coordinate, duration and text properties.

The tool schema you send is minimal, but it automatically converts into a detailed specification that includes all the computer interaction capabilities Claude needs.

Minimal computer tool schema with display size, expanded into "action", "coordinate", "duration" and "text" properties.

The Technical Implementation

To make computer use work, you need a computing environment that can programmatically execute the actions Claude requests. The reference implementation uses a Docker container running Firefox, along with code that can simulate keypresses and mouse movements.

When Claude decides to interact with the computer, it sends a tool use request just like any other tool. Your server receives this request and executes the corresponding action in the containerized environment - whether that's clicking a button, typing text, or taking a screenshot.

The important thing to understand is that Claude isn't directly controlling a computer. It's making tool requests, and your infrastructure translates those requests into actual computer interactions.

Getting Started

You don't need to build this infrastructure from scratch. Anthropic provides a reference implementation that handles all the complex parts for you.

Install any Docker runtime, such as orbstack.dev, get your AWS profile name from the credentials file, then docker run.

To set up computer use, you need:

  1. A Docker runtime installed on your system
  2. An AWS profile configured locally (usually "default")
  3. The reference implementation from the Anthropic quickstarts repository

Once you have these prerequisites, you can start the Docker container with a single command. This gives you access to the same interface shown in the demonstrations - a chat interface on the left where you can talk to Claude, and a browser environment on the right where Claude can interact with web pages and applications.

Claude Computer Use Demo: a chat panel warning never to give access to sensitive accounts or data, beside Firefox.

The setup process is straightforward, and the full setup guide is available in the Anthropic quickstarts repository on GitHub. This reference implementation provides everything you need to start experimenting with Claude's computer use capabilities in a safe, contained environment.