Loading
Loading

Claude's vision capabilities allow you to include images in your messages and ask Claude to analyze, compare, count objects, or perform virtually any visual task you can imagine. This opens up powerful possibilities for applications ranging from document analysis to automated assessments.

Image Handling Basics

When working with images in Claude, you need to understand a few key limitations:

  • Up to 20 images across all messages in a single request
  • Max size of 3.75MB
  • Max height/width of 8000px
  • Each image counts as a certain number of tokens: tokens = ⌈width / 28⌉ × ⌈height / 28⌉

A slide with the image limits listed above and an older token formula, beside the Python code shown below that sends image.png bytes.

To include an image, you add it as another type of message part. For each image you want to send, you include one image part in your user message. The structure looks like this:

python
with open("image.png", "rb") as f:
    image_bytes = f.read()

add_user_message(messages, [
    {
        "image": {
            "format": "png",
            "source": {"bytes": image_bytes}
        }
    },
    {"text": "What do you see in this image?"}
])

Multiple Images

You can send multiple images in a single message by adding multiple image parts. Claude can then analyze relationships between images, compare them, or answer questions that require understanding multiple visual inputs.

User message of two image parts plus the text "Is there a common theme between both images?", then Claude's text reply.

Prompting Techniques

The most important thing to understand about Claude's vision capabilities is that all the same prompting engineering techniques apply to images. You can dramatically increase Claude's vision accuracy by providing guidelines, analysis steps, or using one-shot/multi-shot examples.

Claude answers "I count 13 marbles in this image" for a photo labeled "Image has 12 marbles", marked wrong with a red X.

For example, instead of simply asking "How many marbles are in this image?", you can provide a structured approach:

Analyze this image of marbles and determine the exact count using this methodology:
1. Begin by identifying each unique marble one at a time. Assign each a number as you identify it.
2. Verify your result by counting with a different method. Start from the bottom-left corner and work row by row, from left to right.
What is the exact, verified number of marbles in this image?

A marble photo and the step-by-step counting prompt go to Claude, whose reply "I count 12 marbles in this image" is correct.

Another effective technique is one-shot prompting, where you provide an example image with the correct analysis before asking Claude to analyze your target image:

An example photo labeled as 11 marbles, then a target photo; Claude correctly replies "I count 12 marbles in this image".

Real-World Example: Fire Risk Assessments

A practical application of Claude's vision capabilities is automated fire risk assessment for insurance companies. Instead of sending inspectors to each property, companies can use high-resolution satellite imagery and ask Claude to evaluate fire risks.

Annotated satellite photo of a house surrounded by dense trees, with arrows marking the three risk features listed below.

The system can analyze several key factors:

  • Dense, close-packed trees near the residence
  • Difficult access routes for emergency vehicles
  • Branches overhanging the residence
  • Overall tree density and spacing

Here's how you might structure such an analysis:

python
with open('./images/prop7.png', 'rb') as f:
    image_bytes = f.read()

messages = []

add_user_message(messages, [
    {"image": {"format": "png", "source": {"bytes": image_bytes}}},
    {"text": prompt}
])

response = chat(messages)

The key to success with this type of complex visual analysis is providing detailed, structured prompts that guide Claude through specific analysis steps rather than asking for a simple assessment.

Remember: when working with images, don't fall into the trap of using simple prompts. Apply the same prompt engineering techniques you've learned for text-based interactions to dramatically improve Claude's visual analysis accuracy.