Loading
Loading

Now that we have our MCP server working, it's time to build the client side. The client is what allows our application to communicate with the MCP server and access its functionality.

Understanding the Client Architecture

Before diving into the code, let's clarify an important point about MCP projects. Normally, you'd implement either an MCP client or an MCP server - not both. We're building both in this project just so you can see how they work together.

Diagram of our server containing the MCP client, which connects both ways to a separate MCP server.

The MCP client consists of two main components working together:

Diagram of mcp_client.py containing the MCP Client and the Client Session, which connects to a separate MCP server.

  • MCP Client - A custom class we create to make using the session easier
  • Client Session - The actual connection to the server (part of the MCP Python SDK)

The client session handles the low-level communication but requires careful resource cleanup when your program shuts down. That's why we wrap it in our own class - to manage that cleanup automatically.

How the Client Fits Into Our Application

Remember our application flow diagram? The client plays a crucial role in two key moments:

Sequence diagram of the application flow, highlighting where our CLI code uses the client to list tools and to call a tool.

Our CLI code uses the client to:

  • Get a list of available tools to send to Claude
  • Execute tools when Claude requests them

Implementing Core Client Functions

Let's implement the two essential functions: list_tools and call_tool.

For list_tools, we need to connect to our session and request the available tools:

python
async def list_tools(self) -> list[types.Tool]:
    result = await self.session().list_tools()
    return result.tools

For call_tool, we pass the tool name and input parameters to the server:

python
async def call_tool(
    self, tool_name: str, tool_input: dict
) -> types.CallToolResult | None:
    return await self.session().call_tool(tool_name, tool_input)

That's it! The session handles all the complex communication details for us.

Testing the Client

The client file includes a simple test harness at the bottom. You can run it directly to verify everything works:

bash
uv run mcp_client.py

This will connect to your MCP server and print out the available tools. You should see output showing your tool definitions, including names, descriptions, and input schemas.

Important Schema Differences

Here's a gotcha you need to know about: MCP tool definitions don't exactly match what Claude expects. The MCP spec has its own format for tool schemas, which is slightly different from what Bedrock requires.

Don't worry - there's already code in the project that handles this conversion automatically. The to_bedrock_tools function in core/bedrock.py translates MCP tool definitions into the format Claude understands.

Testing with Claude

Now that both the server and client are working, you can test the complete flow. Try running your main application and asking Claude to read a document:

bash
uv run main.py

Then ask: "What is the contents of the report.pdf document?"

Claude will:

  1. Receive the list of available tools from your client
  2. Decide to use the read_doc_contents tool
  3. Your client will execute that tool on the MCP server
  4. Claude will receive the document contents and respond

The client acts as the bridge between your application code and the MCP server, making it easy to expose server functionality to Claude and other parts of your system.