Loading

Implementing the RAG flow

Lesson 3715 min
Loading

This walkthrough demonstrates the complete RAG (Retrieval-Augmented Generation) implementation using a practical example. We'll build a vector database from scratch and execute all five steps of the RAG workflow using a sample report document.

Setting Up the Vector Database

The implementation uses a custom VectorIndex class that handles storing embeddings and performing similarity searches. This class provides the core functionality we need for our vector database operations.

The Five-Step RAG Implementation

Step 1: Chunk the Text by Section

First, we load and chunk our source document using the same section-based chunking approach from earlier:

python
with open("./report.md", "r") as f:
    text = f.read()

chunks = chunk_by_section(text)

This breaks our report into logical sections that can be processed independently.

Step 2: Generate Embeddings for Each Chunk

Next, we create embeddings for every chunk using a list comprehension:

python
embeddings = [generate_embedding(chunk) for chunk in chunks]

This step involves multiple API calls, so it takes some time to complete. Each chunk gets converted into a numerical vector representation.

Step 3: Store Embeddings in the Vector Database

Now we create our vector store and populate it with both embeddings and their associated text:

python
store = VectorIndex()

for embedding, chunk in zip(embeddings, chunks):
    store.add_vector(embedding, {"content": chunk})

The key insight here is that we store both the embedding and the original text. Just getting back a list of numbers isn't useful - we need the actual text content that corresponds to those embeddings. This metadata allows us to retrieve meaningful results later.

Step 4: Generate User Query Embedding

When a user asks a question, we convert it to the same embedding format:

python
user_embedding = generate_embedding("What did the software engineering dept do last year?")

This creates a vector representation of the user's question that can be compared against our stored embeddings.

Step 5: Search and Retrieve Relevant Chunks

Finally, we search our vector store to find the most similar content:

python
results = store.search(user_embedding, 2)

for doc, distance in results:
    print(distance, "\n", doc["content"][0:200], "\n")

This returns the two most relevant chunks along with their cosine distance scores. Lower distances indicate higher similarity.

User query vector "0.1, 0.89" goes to the vector database, which returns "0.295, 0.955" for the software engineering section.

Understanding the Results

The search returns results ranked by relevance. In our example, the software engineering section had the lowest distance (0.71), making it the most relevant match. The methodology section came second with a distance of 0.72.

The distance metric helps you understand how confident the system is about the relevance of each result. Closer distances mean better matches to the user's query.

Why Store Text with Embeddings

A crucial design decision is storing the original text alongside each embedding. Without this, you'd only get back arrays of numbers, which aren't useful for generating responses. By including the source text, you can immediately use the retrieved chunks to provide context for your language model.

This completes the core RAG workflow, though there are additional optimizations and improvements that can enhance performance in real-world scenarios.