Loading
Loading

Model Context Protocol (MCP) is a communication layer that provides Claude with context and tools without requiring you to write a bunch of tedious integration code. Instead of building every tool function yourself, MCP shifts that burden to specialized servers that handle the heavy lifting.

Our server's MCP Client connects to two MCP Servers that each hold tools, prompts and resources and call an outside service.

When you first encounter MCP, you'll see diagrams showing the basic architecture: an MCP Client (your server) connects to MCP Servers that contain tools, prompts, and resources. Each MCP Server acts as an interface to outside services like GitHub, AWS, or databases.

The Problem MCP Solves

Let's say you're building a chat interface where users can ask Claude about their GitHub data - questions like "What open pull requests are there across all my repositories?" To handle this without MCP, you'd need to create tools for every GitHub operation you want to support.

Mockup of the sample chat app: the user question quoted above, an AI reply showing three dots, and a Send button.

GitHub has massive functionality - repositories, pull requests, issues, projects, and much more. Building a complete GitHub integration means authoring an incredible number of tool schemas and functions:

Our server holding eight GitHub tools such as get_repos and search_issues, each with its own schema and function.

This creates a lot of code that you have to write, test, and maintain. That's where MCP comes in.

How MCP Works

MCP shifts the burden of tool definitions and execution from your server to dedicated MCP Servers. Instead of writing all those GitHub tools yourself, you connect to a GitHub MCP Server that already has them implemented.

Our server holds the get_repos tool with its "schema" and "fn", and exchanges messages with an empty MCP Server and Claude.

The MCP Server acts as a wrapper around the outside service, providing pre-built tools that Claude can use. You get access to all that GitHub functionality without writing any of the integration code yourself.

Our server talks both ways with Claude and a GitHub MCP server whose get_repos tool, a schema and a function, calls GitHub.

Common Questions

Who authors MCP Servers?

Anyone can create an MCP Server implementation. Often, service providers themselves will make their own official implementations. For example, AWS might release an official MCP Server with tools for their various services.

How is this different from calling APIs directly?

When you call a service's API directly, you still have to write the tool schemas and function implementations yourself. MCP Servers provide those tool schemas and functions already defined for you, saving you development time.

Question and answer table on who authors MCP Servers, how they differ from calling an API directly, and from tool use.

Isn't MCP just the same as tool use?

This is a common misconception. MCP Servers and tool use are complementary but different concepts. Tool use is about Claude calling functions to accomplish tasks. MCP is about who provides those functions - instead of you writing them, someone else has already implemented them in an MCP Server.

The key insight is that MCP Servers provide tool schemas and functions already defined for you, while direct tool use requires you to author everything yourself. Both involve Claude using tools, but MCP dramatically reduces the development work required on your end.