Loading
Loading

Tools allow Claude to access information from the outside world, solving one of its key limitations. By default, Claude only has access to information it was trained on, which means it can't provide current information like today's weather or recent news.

A chat app asks Claude about the weather in San Francisco, and Claude replies that it has no up-to-date weather information.

When a user asks "What's the weather in San Francisco, California?" Claude will typically respond with "I'm sorry, but I don't have access to up-to-date weather information." Tools fix this problem by creating a bridge between Claude and external data sources.

How Tool Use Works

The tool use process follows a specific flow that involves multiple back-and-forth communications between your server and Claude:

Diagram of the four messages exchanged between our server and Claude during tool use, described step by step below.

  1. Initial Request: You send Claude a question along with instructions on how to get extra data
  2. Tool Request: Claude analyzes the question and asks for specific external data it needs
  3. Data Retrieval: Your server runs code to fetch the requested information
  4. Final Response: Claude uses the external data to provide a complete, informed answer

Weather Example in Practice

Here's how the tool use flow works for a weather query:

Diagram of the four messages between our server and Claude for a weather query, described step by step below.

When a user asks about weather, you include details on how to retrieve current weather data in your initial request to Claude. Claude recognizes it needs current weather information and asks your server to get it. Your server calls a weather API, retrieves the live data, and sends it back to Claude. Finally, Claude combines the original question with the fresh weather data to provide an accurate, current response.

Implementation Challenges

Tool use can feel confusing because there's a disconnect between the logical flow and how you actually write the code. The implementation doesn't follow the same order as the conceptual steps:

Tool use flow marked with the code for each step, in order: JSON schema, ToolUse part, tool function, ToolResult part.

In practice, you often need to:

  • Write the tool function first
  • Create a JSON schema specification
  • Handle the ToolUse and ToolResult parts
  • Include the schema with your request

This jumping around between different parts of the implementation is why tool use initially seems complex. The key is understanding that each step in the logical flow requires specific code components that you'll build in a different order than they execute.

In the following videos, we'll implement tool use step by step, frequently referencing this flow diagram to keep track of which piece we're currently building.