Loading
Loading

After creating your tool function, the next step is writing a JSON schema to describe it. This schema tells Claude what arguments your function expects and how to use it properly. While the configuration might look intimidating at first, it's actually straightforward once you understand the process.

Understanding JSON Schema

JSON Schema isn't something invented just for AI tools - it's been around for years as a standard way to validate data. The schema has two main parts: the name and description at the top (which help Claude understand when to use the tool), and the actual schema that describes the function's arguments.

A get_weather toolSpec with its name and description boxed at the top and an inputSchema requiring "location" boxed below.

The top section contains the tool's name and description, which helps Claude understand when to use it. The bottom section is the actual schema that describes your function's arguments in detail.

Creating a JSON Schema: Step-by-Step

Here's the simplest way to create a JSON schema for any function:

Step 1: Write a Dictionary with Sample Data

Take your function and create a dictionary of all keyword arguments with sample data. For example, if you have a function like this:

python
def process_data(ids, profile, primary_id, value):
    pass

Create a dictionary with sample values:

Dictionary for process_data: "ids" is a list with 1, "profile" has "active" True, "primary_id" is "abc", "value" is 20.

Step 2: Convert to JSON

Convert your Python dictionary to proper JSON format. The main difference is changing Python's True to JSON's true.

The step 1 dictionary as JSON, same values with ids 1, primary_id "abc" and value 20, except "active" is now lowercase true.

Step 3: Use an Online Converter

Search for "JSON to JSON Schema converter" and use one of the many free online tools. Paste your JSON data and let it generate the schema automatically.

Online JSON to JSON Schema converter: the sample JSON pasted in, a Generate Schema button, and the inferred schema under it.

The tool will analyze your sample data and create a proper schema structure. Remove any $schema declarations from the output - you don't need them.

Step 4: Add Descriptions

The most important step is adding detailed descriptions to each property. These descriptions help Claude understand exactly what each argument does and how to use it.

JSON schema where the ids array of numbers and the primary_id string each gain a "description" key set to three dots.

Writing Good Descriptions

When writing descriptions for your tools and properties, follow these best practices:

  • Explain what the tool does, when to use it, and what it returns
  • Aim for 3-4 sentences in your tool description
  • Provide super detailed descriptions for each property
  • If you're stuck, paste your function into Claude and ask it to write descriptions for you

Here's an example of a well-described tool schema:

JSON Schema for get_weather, returning temperature, conditions and humidity, with a required "location" such as "London,UK".

Notice how the description clearly explains what the weather tool does, when to use it, what data it returns, and provides specific examples of valid location formats.

Putting It All Together

Your final JSON schema should look something like this structure, with the toolSpec containing the name, description, and inputSchema with the detailed argument specifications:

The get_weather toolSpec schema: name, a multi-sentence description, and inputSchema with a required location string.

The schema acts as a contract between your code and Claude, ensuring that when Claude decides to use your tool, it knows exactly what information to provide and in what format. This clear communication is what makes tool use reliable and effective.