Loading
Loading

Making your first API request to AWS Bedrock requires three essential components: a Bedrock Runtime Client to connect to the service, a Model ID to specify which model you want to run, and a User Message containing the text you want to feed into the model.

Setting Up the Bedrock Client

The client signs every request with your AWS credentials, so set those up before you start. Install the AWS CLI, then set up your credentials with aws configure or another option from the AWS guide to CLI credentials. Without credentials, your first request stops with NoCredentialsError.

Install boto3 with pip install boto3. Then create a client to connect to the Bedrock runtime service:

python
import boto3

client = boto3.client("bedrock-runtime", region_name="us-west-2")

Understanding Model IDs and Regional Availability

Here's where things get tricky. Not every model is available in every AWS region. If you try to run a model that doesn't exist in your chosen region, you'll get a cryptic error message saying the model doesn't exist.

Request to run model ID "anthropic.claude-v1" arriving at the AWS region us-west-2, where that model is named Claude Sonnet.

For example, if Claude Sonnet is available in us-west-2 but you're making requests from us-east-1, your request will fail.

A request to run model ID "anthropic.claude-v1" returns an error in us-east-1, which has no model, but it is in us-west-2.

Using Inference Profiles

Inference profiles solve the regional availability problem by automatically routing your requests to a region where your chosen model is actually hosted.

Example inference profile named US Anthropic Claude Sonnet: profile ID us.profile.claude-v1, model ID anthropic.claude-v1.

Instead of tracking which models are in which regions, you can use an inference profile that knows the model is available in multiple regions like us-west-2 and us-east-2.

A request to run inference profile "us.profile.claude-v1" in us-east-1 is routed to anthropic.claude-v1 in us-west-2.

When you make a request using an inference profile, AWS automatically routes it to the correct region where your model exists, even if you're connecting from a different region.

To find inference profile IDs, go to the AWS Bedrock console and look under "Cross-region inference" rather than using the model ID from the main model catalog page.

AWS Bedrock console, Cross-region inference page, listing inference profiles with a copy button beside each profile ID.

Copy the inference profile ID for your chosen model. The examples in this course use Claude Haiku 4.5, whose inference profile ID is us.anthropic.claude-haiku-4-5-20251001-v1:0:

python
model_id = "us.anthropic.claude-haiku-4-5-20251001-v1:0"

Creating User Messages

User messages have a specific structure that might look overly complex at first, but there's a good reason for it:

python
user_message = {
    "role": "user",
    "content": [
        {"text": "What's 1+1?"}
    ]
}

The content is a list because a single message can contain different types of content - text, images, or other media types. This structure allows you to send multimodal requests.

A user message whose content list holds an image block, format png with source bytes, then the text "What's in this image?".

Making the Request

Now you can make your API call using the converse method:

python
response = client.converse(
    modelId=model_id,
    messages=[user_message]
)

The response contains a lot of metadata, but to get just the generated text, you need to navigate through the response structure:

python
response["output"]["message"]["content"][0]["text"]

Understanding Message Types

There are two main message types you'll work with:

  • User messages - Content you want to feed into the model (role: "user")
  • Assistant messages - Content the model has produced (role: "assistant")

Chat window labeling the message "Define quantum computing" as the user message and the AI reply as the assistant message.

Both message types follow the same structure with a role and content list. This consistency makes it easy to build conversations by alternating between user and assistant messages.

The assistant message you get back from Bedrock follows the exact same format as your user message, just with a different role. This standardized structure makes it straightforward to chain multiple requests together for longer conversations.