Loading
Loading

Now that we've built our MCP server, let's recap the three core server primitives and understand when to use each one. The key insight is that each primitive is controlled by a different part of your application stack.

Tools, resources and prompts compared: Claude controls tools, our app controls resources, the user controls prompts.

Tools: Model-Controlled

Tools are controlled entirely by Claude. The AI model decides when to call these functions, and the results are used directly by Claude to accomplish tasks.

Use tools when you want to give Claude additional capabilities. For example, if you ask Claude to calculate the square root of 3 using JavaScript, Claude will automatically decide to use a JavaScript execution tool to provide the answer.

The three MCP server primitives compared: Claude controls tools, our app controls resources and the user controls prompts.

The decision to use the tool was 100% model-controlled - Claude recognized it needed to execute code and chose the appropriate tool without any prompting from the application or user.

Resources: App-Controlled

Resources are controlled by your application code. Your app decides when to fetch resource data and how to use it, typically for UI purposes or to add context to conversations.

Use resources when you need to get data into your app. Common examples include:

  • Populating autocomplete options in your UI
  • Fetching documents to display in a file picker
  • Adding context to messages before sending them to Claude

In Claude's web interface, the "Add from Google Drive" feature demonstrates this perfectly. The application fetches a list of available documents and displays them in the UI, then injects the selected document's content into the chat context.

Prompts: User-Controlled

Prompts are controlled by users. They decide when to trigger these predefined workflows through direct actions like clicking buttons, selecting menu options, or using slash commands.

Use prompts when you want to implement predefined workflows that users can easily access. In Claude's interface, you'll see workflow buttons below the chat input that let users quickly start common tasks like writing, learning, or coding.

Choosing the Right Primitive

When building your MCP server, think about who needs to control each piece of functionality:

  • Need to extend Claude's capabilities? Use tools
  • Need to get data into your app's UI? Use resources
  • Need to offer users predefined workflows? Use prompts

These are high-level guidelines to help you choose the right primitive based on your specific use case. Each serves a different part of the application stack - tools serve the model, resources serve the app, and prompts serve the users.