Loading
Loading

When building prompt evaluation workflows, graders provide objective signals about output quality. A grader takes model output and returns some kind of measurable feedback - typically a number between 1-10, where 10 represents high quality and 1 represents poor quality.

Types of Graders

Code, model and human graders, each with its uses listed below; model and human graders can also compare two versions.

There are three main approaches to grading model outputs:

  • Code graders - Programmatically evaluate outputs using custom logic
  • Model graders - Use another AI model to assess quality
  • Human graders - Have people manually review and score outputs

Code Graders

Code graders let you implement any programmatic check you can imagine. Common uses include:

  • Checking output length
  • Verifying output does/doesn't have certain words
  • Syntax validation for JSON, Python, or regex
  • Readability scores

The only requirement is that your code returns some measurable signal when it runs.

Model Graders

Model graders make an additional API request to evaluate the original output. This approach offers tremendous flexibility for assessing:

  • Response quality
  • Quality of instruction following
  • Completeness
  • Helpfulness
  • Safety

Human Graders

Human graders provide the most flexibility but are time-intensive and tedious. They're useful for evaluating:

  • General response quality
  • Comprehensiveness
  • Depth
  • Conciseness
  • Relevance

Defining Evaluation Criteria

The question of how we will know if our prompt is producing good outputs, with the three criteria listed below.

Before implementing any grader, you need clear evaluation criteria. For a code generation prompt, you might focus on:

  • Format - Should return only Python, JSON, or Regex without explanation
  • Valid Syntax - Produced code should have valid syntax
  • Task Following - Response should directly address the user's task with accurate code

Format and valid syntax grouped under a code grader, and task following under a model grader, as described below.

The first two criteria work well with code graders, while task following is better suited for model graders due to their flexibility.

Implementing a Model Grader

Here's how to build a model grader function:

python
def grade_by_model(test_case, output):
    # Create evaluation prompt
    eval_prompt = f"""
    You are an expert code reviewer. Evaluate this AI-generated solution.
    
    Task: {test_case["task"]}
    Solution: {output}
    
    Provide your evaluation as a structured JSON object with:
    - "strengths": An array of 1-3 key strengths
    - "weaknesses": An array of 1-3 key areas for improvement  
    - "reasoning": A concise explanation of your assessment
    - "score": A number between 1-10
    """
    
    messages = []
    add_user_message(messages, eval_prompt)
    add_assistant_message(messages, "```json")

    eval_text = chat(messages, stop_sequences=["```"])
    return json.loads(eval_text)

The key insight is asking for strengths, weaknesses, and reasoning alongside the score. Without this context, models tend to default to middling scores around 6.

Integrating the Grader

Update your test case function to use the model grader:

python
def run_test_case(test_case):
    output = run_prompt(test_case)

    # Get model evaluation
    model_grade = grade_by_model(test_case, output)
    score = model_grade["score"]
    reasoning = model_grade["reasoning"]

    return {
        "output": output,
        "test_case": test_case,
        "score": score,
        "reasoning": reasoning
    }

Calculating Average Scores

To get an overall performance metric, calculate the average score across all test cases:

python
from statistics import mean

def run_eval(dataset):
    results = []

    for test_case in dataset:
        result = run_test_case(test_case)
        results.append(result)

    average_score = mean([result["score"] for result in results])
    print(f"Average score: {average_score}")

    return results

This gives you a concrete, objective metric to track prompt performance over time. While model graders can be somewhat inconsistent, they provide a starting point for measuring and improving your prompts systematically.