Loading
Loading

The code we've written so far simulates a very simple exchange with Claude. But what happens when you want to continue a conversation? When you ask a follow-up question like "And 3 more?" after asking "What's 1+1?", you might expect Claude to understand you're asking about adding 3 to the previous result of 2.

Chat app where the AI replies "The answer is 2." then "Adding 3 to 2 would result in 5." to a follow-up question.

However, there's something critical you need to understand about the Bedrock API and Claude itself.

No Message Storage

Bedrock and Claude do not store any messages. None of the messages you send get stored, and none of the responses you receive are stored either. Each API call is completely independent.

Bedrock and Claude do not store any messages, so a conversation needs the two steps listed below.

To have a conversation with multiple messages that maintain context, you need to:

  • Manually maintain a list of all messages in your code
  • Provide that entire list of messages with each follow-up request

Why Context Matters

Let's see what happens without proper context. If you send just "And 3 more?" as a standalone message, Claude has no idea what you're referring to. It will do its best to respond, but the answer won't make sense because it lacks the context of your previous conversation.

Request with only the user message "And 3 more?" goes to AWS, which replies with an assistant message of six question marks.

When you send only the follow-up question, Claude sees just that isolated message and tries to respond without knowing about the previous "What's 1+1?" exchange.

A request to AWS with one user message, "What's 1 + 1?", and the assistant reply "1 + 1 is 2." coming back.

Building Conversation Context

To maintain context, you need to include the full conversation history in each request. Here's how it works:

Messages sent to AWS: user "What's 1 + 1?", assistant "1 + 1 is 2." and user "And 3 more?"; the reply is "3 + 2 is 5".

Your message list should contain all previous exchanges - both user messages and assistant responses. When you send this complete context, Claude can understand that "And 3 more?" refers to adding 3 to the previous result of 2.

Helper Functions for Message Management

To make conversation management easier, you can create helper functions:

python
def add_user_message(messages, text):
    user_message = {
        "role": "user",
        "content": [
            {"text": text}
        ]
    }
    messages.append(user_message)

def add_assistant_message(messages, text):
    assistant_message = {
        "role": "assistant", 
        "content": [
            {"text": text}
        ]
    }
    messages.append(assistant_message)

def chat(messages):
    response = client.converse(
        modelId=model_id,
        messages=messages
    )
    return response["output"]["message"]["content"][0]["text"]

Implementing Multi-Turn Conversations

Here's how to build a conversation step by step:

python
# Make a starting list of messages
messages = []

# Add in the initial user question of "What's 1+1?"
add_user_message(messages, "What's 1+1?")

# Pass the list of messages into chat to get an answer
answer = chat(messages)

# Take the answer and add it as an assistant message into our list
add_assistant_message(messages, answer)

# Add in the user's followup question
add_user_message(messages, "And 3 more added to that?")

# Call chat again with the list of messages to get a final answer
answer = chat(messages)
print(answer)

This approach ensures Claude has the full context and can respond appropriately: "Starting with the result of 1+1 = 2, if we add 3 more to that, we get: 2 + 3 = 5"

Message Role Alternation

When building your message list, always ensure that message roles alternate properly:

Four alternating messages: user "What's 1 + 1?", assistant "1 + 1 is 2.", user "And 3 more?", assistant "3 + 2 is 5".

Your conversation should follow the pattern: user → assistant → user → assistant. Never have two user messages in a row or two assistant messages in a row. This alternating pattern is required by the API and reflects natural conversation flow.

While this manual message management might seem tedious at first, you'll quickly get used to it. This pattern is fundamental to building any application that needs to maintain conversational context with Claude.