Loading

Multi-Turn conversations with tools

Lesson 279 min
Loading

Building multi-turn conversations with tool use requires handling different response types from Claude. When Claude responds, it might need to use a tool, or it might provide a direct answer. Your code needs to handle both scenarios gracefully.

The Problem with Simple Tool Integration

If you just add tool results to every conversation, you'll run into issues. When Claude answers a simple question like "What is 1+1?", it doesn't need any tools. But if your code always tries to process tool results, you'll end up adding empty messages to your conversation history.

The solution is to check the stop_reason that comes back with every Claude response. This tells you why Claude stopped generating - whether it finished naturally or because it wants to use a tool.

Stop Reasons

Table of the four stop reasons listed below, with the workflow step bar highlighting "Call Claude with JSON Schema".

Claude can stop for several reasons:

  • "tool_use" - The model wants to call a tool
  • "end_turn" - Model finished generating its response
  • "max_tokens" - Hit the output limit
  • "stop_sequence" - Encountered a stop sequence you provided

Improving the Chat Function

First, update your chat function to return more information. Instead of just returning text and parts separately, return a dictionary with everything you need:

python
def chat(messages, tools=None, system=None, **kwargs):
    # ... existing code ...
    
    return {
        "parts": parts,
        "stop_reason": response["stopReason"],
        "text": "\n".join([p["text"] for p in parts if "text" in p])
    }

This approach extracts all text content from the response parts, which is more robust than assuming the first part is always text.

Building a Conversation Loop

Create a function that handles the full conversation flow:

python
def run_conversation(messages):
    while True:
        result = chat(messages, tools=[get_current_datetime_schema])
        
        add_assistant_message(messages, result["parts"])
        print(result["text"])
        
        if result["stop_reason"] != "tool_use":
            break
            
        tool_result_parts = run_tools(result["parts"])
        add_user_message(messages, tool_result_parts)
    
    return messages

This loop continues until Claude stops for a reason other than tool use. Each iteration:

  1. Sends the current messages to Claude
  2. Adds Claude's response to the message history
  3. Checks if Claude wants to use a tool
  4. If so, runs the tools and adds results back to the conversation
  5. If not, exits the loop

Testing the Implementation

This approach handles both tool-requiring and simple questions:

python
# Tool-requiring question
messages = []
add_user_message(messages, "What time is it?")
run_conversation(messages)

# Simple question  
messages = []
add_user_message(messages, "What is 1+1?")
run_conversation(messages)

For time questions, Claude will use the datetime tool. For math questions, it responds directly without any tool calls. The conversation loop adapts automatically based on Claude's stop reason.

This pattern scales well when you add more tools - the same loop handles any combination of tool use and direct responses, making your conversational AI more robust and natural.