Loading
Loading

Running multiple instances of Claude Code in parallel is one of the biggest productivity gains you can achieve. Since Claude is lightweight, you can easily spin up several copies, assign each a different task, and have them work simultaneously. This effectively gives you a team of virtual software engineers working on your project.

The Challenge: File Conflicts

The main problem with parallel instances is that they might try to modify the same files at the same time. This can lead to conflicting or invalid code since each instance isn't aware of what the others are doing.

Three Claude Code instances working on one project: "Add logging", "Support .pptx files", "Investigate failing test".

The solution is to give each Claude instance its own separate workspace. Each instance works with its own copy of your project, makes changes in isolation, and then merges those changes back into your main project.

Four Claude Code instances, each with its own copy of your project, for tasks such as "Define a resource" and "Add logging".

Git Worktrees

Git worktrees are perfect for this workflow. If your project is already managed by Git, you can use worktrees immediately. They're like an extension of Git's branching functionality that lets you create complete copies of your project in separate directories on your machine.

Branch feature_a in Folder One and feature_b in Folder Two, each with the same main.py, tools/document.py and tools/math.py.

Each worktree corresponds to a separate branch. You can have one folder for feature A and another for feature B, each containing a complete copy of your codebase. Then you run separate Claude Code instances in each worktree, working in total isolation.

Diagram of the feature_a and feature_b worktree branches, each with one commit, merging back into the main branch.

Once each Claude instance finishes its feature, you commit the work and merge it back into your main branch, just like merging any normal Git branch.

Prompt to create a worktree named feature_a in the .trees folder, stop if it exists, symlink .venv, and launch VS Code.

Automating Worktree Creation

This might sound complicated to manage, but you can delegate the entire workflow to Claude Code itself. You can write a prompt that asks Claude to:

  1. Create a new git worktree in a specific folder
  2. Symlink dependencies that aren't tracked by Git
  3. Launch a new VS Code instance in that directory

Prompt to create a worktree named feature_a in .trees: stop if it exists, symlink .venv, launch VS Code with "code".

Custom Commands

Rather than copying and pasting long prompts every time, you can create custom slash commands in Claude Code. Add a .md file to .claude/commands to create a custom command.

A second VS Code window named feature_a, running Claude Code in the worktree copy of the project files.

The custom command can reference $ARGUMENTS, which gets replaced with whatever arguments you pass to your command. For example:

  • /project:create_worktree feature_a creates a worktree named "feature_a"
  • /project:create_worktree develop creates a worktree named "develop"

Parallel Development in Action

Here's how the complete workflow looks in practice. You can create multiple worktrees for different features:

Four VS Code windows with the same project files, labeled "Document tests", "Add Logging", "Add notes tool", "Add math tool".

Each Claude instance works on its assigned task:

  • Update document tests
  • Add logging
  • Add note-taking tools
  • Add a subtract tool

Prompt to merge the $ARGUMENTS worktree in .trees/$ARGUMENTS, using commands such as "git status" to list merge conflicts.

Merging Changes

When the features are complete, you can automate the merge process too. Create another custom command that tells Claude to:

  1. Change into the worktree directory
  2. Examine the latest commit
  3. Change back to the root directory
  4. Merge the worktree branch
  5. Handle any merge conflicts automatically

VS Code with create_worktree.md and merge_worktree.md in .claude/commands, and Claude Code running in the terminal.

Claude can even resolve merge conflicts automatically based on its understanding of the changes made in each branch.

Results

This approach scales to as many parallel instances as you can manage. Instead of working on features sequentially, you can have multiple Claude instances developing different parts of your project simultaneously. It's like having your own team of developers, each working in their own isolated environment before bringing their work together.

The productivity gains are substantial - you're essentially multiplying your development capacity by the number of parallel instances you run.