Loading
Loading

Claude can read and analyze PDF documents just as easily as it handles images. This capability opens up powerful possibilities for document analysis, summarization, and question-answering workflows.

Setting Up PDF Processing

To work with PDFs, you'll need to make a few key changes to the standard message structure. The process is similar to image handling, but with some important differences in the document specification.

First, read your PDF file as binary data:

python
with open("./earth.pdf", "rb") as f:
    file_bytes = f.read()

Document Message Structure

The message structure for PDFs differs from images in several ways. Instead of an "image" object, you'll use a "document" object with these required fields:

python
add_user_message(
    messages,
    [
        {"document": {"format": "pdf", "name": "earth", "source": {"bytes": file_bytes}}},
        {"text": "Summarize this document in one sentence"},
    ],
)

Key points about the document structure:

  • Use "document" instead of "image"
  • Set "format": "pdf"
  • Include a "name" field with the filename without extension
  • The "source" contains the file bytes

When you run this code, Claude analyzes the entire PDF content and provides a comprehensive response. In this case, it successfully summarized the Earth Wikipedia article, demonstrating its ability to process multi-page documents with complex layouts, images, and structured information.

What Claude Can Do with PDFs

Claude can handle various PDF processing tasks:

  • Extract and summarize key information
  • Answer specific questions about document content
  • Analyze document structure and formatting
  • Process multi-page documents efficiently
  • Work with PDFs containing both text and images

The PDF processing capability becomes even more powerful when combined with other features like citations, which allow Claude to reference specific parts of the document in its responses. This makes it particularly useful for research, document analysis, and content extraction workflows.