Loading
Loading

We're going to build our own CLI-based chatbot to better understand how MCP clients and servers work together. This hands-on project will give you practical experience with both sides of the MCP architecture.

What We're Building

Our chatbot will be a command-line interface that allows users to chat with a set of documents. Here's what the system will include:

  • A CLI-based chatbot interface
  • Document reading and editing capabilities for Claude
  • Document "mention" functionality using @doc_name syntax
  • Command execution with /command_name syntax
  • A collection of fake documents stored in memory

Typing @ in a prompt lists deposition.md, design.md, financials.md, outlook.md, plan.md and spec.md, all labeled "Resource".

System Architecture

The project consists of three main components working together:

  • Our MCP Client - Handles user interaction and chat interface
  • Our MCP Server - Provides tools for document operations
  • Document Storage - In-memory collection of various file types

Our server holds our MCP client, which talks both ways with our MCP server, whose tools read and update four documents.

The MCP server will implement two core tools:

  • Tool to read document contents
  • Tool to update document contents

All documents (PDFs, spreadsheets, text files, markdown files) will be stored in memory rather than on disk, keeping the project simple and focused on MCP concepts.

Important Architecture Note

In real-world projects, you typically implement either an MCP client or an MCP server - not both. You might:

  • Build an MCP server to distribute a service to other developers
  • Build an MCP client that connects to existing third-party MCP servers

Diagram of our server containing the MCP client, which connects both ways to a separate MCP server.

Our project implements both components in a single codebase purely for educational purposes, so you can see how clients and servers interact with each other.