Loading
Loading

Prompt caching is a feature that speeds up Claude's responses and reduces the cost of text generation by reusing computational work from previous requests. To understand how this works, let's first look at what normally happens inside Claude during a typical request.

How Claude Normally Processes Requests

When you send a message to Claude, a lot happens behind the scenes before you get a response back. Claude doesn't just immediately start generating text - it first does extensive work on your input message.

A usual request: our server sends Claude one user message, "Summarize this long text:" plus a text placeholder.

Here's what Claude does with your message:

  • Tokenize the prompt
  • Create embeddings for each token
  • Add context based on surrounding text
  • Generate output text

Diagram marking the first three of Claude's four steps as work done on the input message only, before it returns a summary.

All of this preprocessing work happens before Claude generates any actual response. Once Claude finishes processing your request and sends back the response, it throws away all the computational work it just did.

The four processing steps selected inside the Claude box, ready to be dragged into an empty dashed box labeled "Trash".

The Problem with Throwing Away Work

This creates an inefficiency when you're having conversations with Claude. Let's say you make a follow-up request that includes the same message from earlier, plus Claude's previous response, plus a new message to continue the conversation.

Follow up request with the same "Summarize this long text" message, Claude's summary, then "The summary needs more focus on".

When Claude sees that original message again, it has to redo all the same computational work it just threw away moments earlier. Claude essentially thinks: "I just processed this exact message and did all this work, then threw it away. Now I have to do it all over again."

In the follow-up request, Claude points back to the repeated first user message "Summarize this long text" it just processed.

How Prompt Caching Solves This

Prompt caching addresses this inefficiency by saving the computational work instead of discarding it. Here's how it works:

Initial request passing through Claude's four steps to a summary reply, next to an empty Trash box and empty Cache box.

When Claude processes your initial request, instead of throwing away all the preprocessing work, it stores that work in a cache. The cache acts like a lookup table that maps specific input messages to their corresponding computational results.

Cache entry pairing the user message starting "Summarize this long text" with the three preprocessing steps to reuse.

When you make a follow-up request that includes the same content, Claude can check its cache and reuse the previous work instead of starting from scratch.

Key Benefits and Limitations

Claude writes the work done on the prompt "Please summarize this" to the cache, then reads it on the follow-up request.

Prompt caching offers several advantages:

  • Requests that use cached content are cheaper and faster to execute
  • Initial request will write to the cache
  • Follow up requests can read from the cache
  • Cache lives for 5 minutes
  • Only useful if you're repeatedly sending the same content (but this happens extremely frequently)

The cache has a 5-minute lifespan, so it's most beneficial for conversations or workflows where you're making multiple requests with overlapping content within a short timeframe. This pattern is actually very common in real applications - think about chatbots, document analysis tools, or any system that maintains conversation context.

Prompt caching is particularly valuable because many AI applications do repeatedly send the same content. Whether it's system prompts, conversation history, or large documents being analyzed, the same text often appears across multiple requests in a session.