Loading
Loading

Prompt engineering is about taking a prompt you've written and improving it to get more reliable, higher-quality outputs. This process involves writing an initial prompt, evaluating its performance, then systematically applying engineering techniques to improve it step by step.

Prompt evaluation, automated testing of prompts, leads to prompt engineering practices such as structuring with XML tags.

The Iterative Improvement Process

The approach follows a clear cycle: set a goal, write an initial prompt, evaluate it, apply a prompt engineering technique, then re-evaluate to verify better performance. This cycle repeats as you refine your prompt.

Five prompt engineering steps, repeating the last two, and a note to use the improved eval pipeline in 001_prompting.ipynb.

For this tutorial series, we'll work on a practical example: creating a prompt that generates one-day meal plans for athletes based on their height, weight, physical goals, and dietary restrictions.

Setting Up the Evaluation Pipeline

The evaluation uses an improved version of the pipeline from previous modules, wrapped in a PromptEvaluator class that handles dataset generation and model grading. The class supports concurrency to speed up the evaluation process:

python
evaluator = PromptEvaluator(max_concurrent_tasks=5)

Start with a low concurrency value (like 3) to avoid rate limit errors. You can adjust this based on your API quota.

Generating Test Data

The generate_dataset method creates test cases for your prompt. You need to specify:

  • A task description explaining what your prompt should do
  • A specification of the inputs your prompt requires
  • The number of test cases to generate

For the meal planning example:

python
dataset = evaluator.generate_dataset(
    task_description="Write a compact, concise 1 day meal plan for a single athlete",
    prompt_inputs_spec={
        "height": "Athlete's height in cm",
        "weight": "Athlete's weight in kg", 
        "goal": "Goal of the athlete",
        "restrictions": "Dietary restrictions of the athlete"
    },
    num_cases=3
)

Writing Your Initial Prompt

Start with a simple, naive prompt to establish a baseline. The run_prompt function receives the test case inputs and should return the model's response:

python
def run_prompt(prompt_inputs):
    prompt = f"""
    What should this person eat?
    
    - Height: {prompt_inputs["height"]}
    - Weight: {prompt_inputs["weight"]}
    - Goal: {prompt_inputs["goal"]}
    - Dietary restrictions: {prompt_inputs["restrictions"]}
    """
    
    messages = []
    add_user_message(messages, prompt)
    return chat(messages)

Running the Evaluation

The evaluation process compares your prompt's output against expected criteria. You can add extra criteria to guide the grading:

python
results = evaluator.run_evaluation(
    run_prompt_function=run_prompt,
    dataset_file="dataset.json",
    extra_criteria="""
    The output should include:
    - Daily caloric total
    - Macronutrient breakdown  
    - Meals with exact foods, portions, and timing
    """
)

Analyzing Results

The evaluation generates an output.html file that you can open in your browser. This report shows detailed results for each test case, including scores, reasoning, and the actual output generated by your prompt.

Prompt Evaluation Report with 50 test cases, average score 2.3 of 10 and a 0.0 percent pass rate, then a row per case.

Don't be discouraged by low initial scores - that's expected! The initial prompt in this example scored only 2.3 out of 10, but this gives you a clear baseline to improve from.

What's Next

With your baseline established, you can now systematically apply prompt engineering techniques like being more specific, adding output formatting requirements, using structured prompts, and implementing multi-shot examples. Each technique should improve your evaluation score, giving you measurable progress toward your goal.