Loading
Loading

The final step in building our MCP client is implementing prompt functionality. This allows us to list all available prompts from the server and retrieve specific prompts with variables interpolated into them.

Implementing List Prompts

The list_prompts method is straightforward. We call the session's list prompts method and return the prompts:

python
async def list_prompts(self) -> list[types.Prompt]:
    result = await self.session().list_prompts()
    return result.prompts

Getting Individual Prompts

The get_prompt method is more interesting because it handles argument interpolation. When we request a specific prompt, we pass arguments that get injected into the prompt function. For example, if our server has a "format" prompt that expects a doc_id parameter, that value gets passed through and interpolated into the actual prompt text.

python
async def get_prompt(self, prompt_name, args: dict[str, str]):
    result = await self.session().get_prompt(prompt_name, args)
    return result.messages

The method returns messages that form a conversation ready to be fed directly into Claude.

Testing Prompts in Action

When you run the client and type a forward slash, you'll see available prompts as commands. Selecting a prompt like "format" will prompt you to choose from available documents. The system then:

  • Takes the prompt with the document ID interpolated
  • Feeds it directly to Claude as a user message
  • Claude receives both the instructions and the document ID
  • Claude uses available tools to fetch the document content
  • Claude responds with the reformatted result

Typing a forward slash in the client lists "/format", which rewrites the contents of the document in Markdown format.

How Prompts Work

Prompts define a set of user and assistant messages that can be used by the client. These prompts should be high quality, well-tested, and relevant to the overall purpose of your MCP server.

MCP server code: @mcp.prompt names a "format" prompt that rewrites a document in Markdown, with a format_document function.

The workflow is:

  1. Write and evaluate a prompt relevant to your MCP server's purpose
  2. Define the prompt inside your MCP server using the @mcp.prompt decorator
  3. Your client can request that prompt at any time
  4. When requesting the prompt, provide arguments that get passed as keyword arguments to the prompt function
  5. The function uses those arguments to customize the prompt content

This system creates reusable, parameterized prompts that can be shared across different clients and use cases, making your MCP server more versatile and powerful.