Loading

Providing examples in your prompts is one of the most effective prompt engineering techniques you'll use. This approach, known as "one-shot" or "multi-shot" prompting, involves giving Claude sample input/output pairs to guide its responses.

How Examples Work

Let's look at a sentiment analysis example. Say you want Claude to categorize whether a tweet is positive or negative:

The challenge here is sarcasm. A tweet like "Yeah, sure, that was the best movie I've seen since 'Plan 9 from Outer Space'" appears positive on the surface, but it's actually sarcastic and negative (Plan 9 from Outer Space is famously terrible).

Adding Examples to Your Prompt

To handle this, you can add examples that show Claude exactly how to respond:

The key elements are:

  • Clear introduction: "Here is a example input with an ideal response"
  • XML tags for structure: <sample_input> and <ideal_output>
  • Concrete examples that demonstrate the desired behavior

Handling Corner Cases

For tricky scenarios like sarcasm, you can provide multiple examples (multi-shot prompting). Add context to highlight what Claude should watch for:

Be especially careful with tweets that contain sarcasm.
For example:
<sample_input>
Oh yeah, I really needed a flight delay tonight! Excellent!
</sample_input>
<ideal_output>
Negative
</ideal_output>

When to Use Examples

Examples are particularly useful for:

  • Capturing corner cases or edge scenarios
  • Defining complex output formats (like specific JSON structures)
  • Showing Claude exactly what "good" output looks like

Finding Good Examples from Evaluations

When running prompt evaluations, look for your highest-scoring outputs in the HTML report. These make excellent examples to include in your prompt.

Find a response that scored well (ideally a 10, or your highest score), then copy both the input and output to use as your example.

Adding Context to Examples

You can make examples even more effective by explaining why they're good. After your example output, add a brief explanation:

<ideal_output>
[Your example output here]
</ideal_output>

This example meal plan is well-structured, provides detailed information on food choices and quantities, and aligns with the athlete's goals and restrictions.

This helps Claude understand not just what to produce, but why that output is considered ideal.

Best Practices

  • Use XML tags to clearly structure your examples
  • Be explicit about what you're showing Claude
  • Choose representative examples that cover your most important use cases
  • Include corner cases that might trip up the model
  • Explain why examples are good when it's not obvious

One-shot and multi-shot prompting will quickly become essential tools in your prompt engineering toolkit, especially when you need consistent, well-formatted outputs or want to handle tricky edge cases reliably.