Claude Academy
AI Fluency
Products
Resources
Search or ask
Loading
AI Fluency
Products
Resources
Courses
Quiz 6 of 8 · Claude with Amazon Bedrock
Quiz on features of Claude
Academy
/
Courses
/
Claude with Amazon Bedrock
Claude with Amazon Bedrock
Quiz on features of Claude
Quiz 6
3 min
Loading
Previous lesson
Rules of prompt caching
Next lesson
Introducing MCP
Quiz 6 of 8 · Claude with Amazon Bedrock
Quiz on features of Claude
Course introduction
Overview of Claude Models
Working with the API
Accessing the API
Making a request
Multi-Turn conversations
System prompts
Temperature
Streaming
Controlling model output
Structured data
Quiz on working with the API
Quiz
Prompt evaluations
Prompt evaluation
A typical eval workflow
Generating test datasets
Running the eval
Model based grading
Code based grading
Quiz on prompt evaluations
Quiz
Prompt engineering
Prompt engineering
Being clear and direct
Being specific
Structure with XML tags
Providing examples
Quiz on prompt engineering
Quiz
Tool use
Introducing tool use
Tool functions
JSON Schema for tools
Handling tool use responses
Running tool functions
Sending tool results
Multi-Turn conversations with tools
Adding multiple tools
Batch tool use
Structured data with tools
Flexible tool extraction
The text editor tool
Quiz on tool use
Quiz
Retrieval Augmented Generation
Introducing Retrieval Augmented Generation
Text chunking strategies
Text embeddings
The full RAG flow
Implementing the RAG flow
BM25 lexical search
A multi-search RAG pipeline
Reranking results
Contextual retrieval
Quiz on Retrieval Augmented Generation
Quiz
Features of Claude
Extended thinking
Image support
PDF support
Citations
Prompt caching
Rules of prompt caching
Quiz on features of Claude
Quiz
Model Context Protocol
Introducing MCP
MCP clients
Project setup
Defining tools with MCP
The server inspector
Implementing a client
Defining resources
Accessing resources
Defining prompts
Prompts in the client
MCP review
Quiz on Model Context Protocol
Quiz
Agents
Claude Code in action
Enhancements with MCP servers
Parallelizing Claude Code
Automated debugging
Computer Use
How Computer Use works
Qualities of agents
Final assessment
Final assessment quiz
Quiz
Completion badge