Claude Academy
AI Fluency
Products
Resources
Search
Loading
AI Fluency
Products
Resources
Courses
Quiz 7 of 8 · Claude with Amazon Bedrock
Quiz on Model Context Protocol
Academy
/
Courses
/
Claude with Amazon Bedrock
Claude with Amazon Bedrock
Quiz on Model Context Protocol
Quiz 7
6 min
Loading
Previous lesson
MCP review
Next lesson
Claude Code in action
Quiz 7 of 8 · Claude with Amazon Bedrock
Quiz on Model Context Protocol
Course introduction
Overview of Claude Models
Working with the API
Accessing the API
Making a request
Multi-Turn conversations
System prompts
Temperature
Streaming
Controlling model output
Structured data
Quiz on working with the API
Quiz
Prompt evaluations
Prompt evaluation
A typical eval workflow
Generating test datasets
Running the eval
Model based grading
Code based grading
Quiz on prompt evaluations
Quiz
Prompt engineering
Prompt engineering
Being clear and direct
Being specific
Structure with XML tags
Providing examples
Quiz on prompt engineering
Quiz
Tool use
Introducing tool use
Tool functions
JSON Schema for tools
Handling tool use responses
Running tool functions
Sending tool results
Multi-Turn conversations with tools
Adding multiple tools
Batch tool use
Structured data with tools
Flexible tool extraction
The text editor tool
Quiz on tool use
Quiz
Retrieval Augmented Generation
Introducing Retrieval Augmented Generation
Text chunking strategies
Text embeddings
The full RAG flow
Implementing the RAG flow
BM25 lexical search
A multi-search RAG pipeline
Reranking results
Contextual retrieval
Quiz on Retrieval Augmented Generation
Quiz
Features of Claude
Extended thinking
Image support
PDF support
Citations
Prompt caching
Rules of prompt caching
Quiz on features of Claude
Quiz
Model Context Protocol
Introducing MCP
MCP clients
Project setup
Defining tools with MCP
The server inspector
Implementing a client
Defining resources
Accessing resources
Defining prompts
Prompts in the client
MCP review
Quiz on Model Context Protocol
Quiz
Agents
Claude Code in action
Enhancements with MCP servers
Parallelizing Claude Code
Automated debugging
Computer Use
How Computer Use works
Qualities of agents
Final assessment
Final assessment quiz
Quiz
Completion badge