Claude Academy
AI Fluency
Products
Resources
Search or ask
Loading
AI Fluency
Products
Resources
Courses
Quiz 2 of 8 · Claude with Amazon Bedrock
Quiz on prompt evaluations
Academy
/
Courses
/
Claude with Amazon Bedrock
Claude with Amazon Bedrock
Quiz on prompt evaluations
Quiz 2
5 min
Loading
Previous lesson
Code based grading
Next lesson
Prompt engineering
Quiz 2 of 8 · Claude with Amazon Bedrock
Quiz on prompt evaluations
Course introduction
Overview of Claude Models
Working with the API
Accessing the API
Making a request
Multi-Turn conversations
System prompts
Temperature
Streaming
Controlling model output
Structured data
Quiz on working with the API
Quiz
Prompt evaluations
Prompt evaluation
A typical eval workflow
Generating test datasets
Running the eval
Model based grading
Code based grading
Quiz on prompt evaluations
Quiz
Prompt engineering
Prompt engineering
Being clear and direct
Being specific
Structure with XML tags
Providing examples
Quiz on prompt engineering
Quiz
Tool use
Introducing tool use
Tool functions
JSON Schema for tools
Handling tool use responses
Running tool functions
Sending tool results
Multi-Turn conversations with tools
Adding multiple tools
Batch tool use
Structured data with tools
Flexible tool extraction
The text editor tool
Quiz on tool use
Quiz
Retrieval Augmented Generation
Introducing Retrieval Augmented Generation
Text chunking strategies
Text embeddings
The full RAG flow
Implementing the RAG flow
BM25 lexical search
A multi-search RAG pipeline
Reranking results
Contextual retrieval
Quiz on Retrieval Augmented Generation
Quiz
Features of Claude
Extended thinking
Image support
PDF support
Citations
Prompt caching
Rules of prompt caching
Quiz on features of Claude
Quiz
Model Context Protocol
Introducing MCP
MCP clients
Project setup
Defining tools with MCP
The server inspector
Implementing a client
Defining resources
Accessing resources
Defining prompts
Prompts in the client
MCP review
Quiz on Model Context Protocol
Quiz
Agents
Claude Code in action
Enhancements with MCP servers
Parallelizing Claude Code
Automated debugging
Computer Use
How Computer Use works
Qualities of agents
Final assessment
Final assessment quiz
Quiz
Completion badge