Claude Academy
AI Fluency
Products
Resources
Search
Loading
AI Fluency
Products
Resources
Courses
Quiz 5 of 8 · Claude with Amazon Bedrock
Quiz on Retrieval Augmented Generation
Academy
/
Courses
/
Claude with Amazon Bedrock
Claude with Amazon Bedrock
Quiz on Retrieval Augmented Generation
Quiz 5
4 min
Loading
Previous lesson
Contextual retrieval
Next lesson
Extended thinking
Quiz 5 of 8 · Claude with Amazon Bedrock
Quiz on Retrieval Augmented Generation
Course introduction
Overview of Claude Models
Working with the API
Accessing the API
Making a request
Multi-Turn conversations
System prompts
Temperature
Streaming
Controlling model output
Structured data
Quiz on working with the API
Quiz
Prompt evaluations
Prompt evaluation
A typical eval workflow
Generating test datasets
Running the eval
Model based grading
Code based grading
Quiz on prompt evaluations
Quiz
Prompt engineering
Prompt engineering
Being clear and direct
Being specific
Structure with XML tags
Providing examples
Quiz on prompt engineering
Quiz
Tool use
Introducing tool use
Tool functions
JSON Schema for tools
Handling tool use responses
Running tool functions
Sending tool results
Multi-Turn conversations with tools
Adding multiple tools
Batch tool use
Structured data with tools
Flexible tool extraction
The text editor tool
Quiz on tool use
Quiz
Retrieval Augmented Generation
Introducing Retrieval Augmented Generation
Text chunking strategies
Text embeddings
The full RAG flow
Implementing the RAG flow
BM25 lexical search
A multi-search RAG pipeline
Reranking results
Contextual retrieval
Quiz on Retrieval Augmented Generation
Quiz
Features of Claude
Extended thinking
Image support
PDF support
Citations
Prompt caching
Rules of prompt caching
Quiz on features of Claude
Quiz
Model Context Protocol
Introducing MCP
MCP clients
Project setup
Defining tools with MCP
The server inspector
Implementing a client
Defining resources
Accessing resources
Defining prompts
Prompts in the client
MCP review
Quiz on Model Context Protocol
Quiz
Agents
Claude Code in action
Enhancements with MCP servers
Parallelizing Claude Code
Automated debugging
Computer Use
How Computer Use works
Qualities of agents
Final assessment
Final assessment quiz
Quiz
Completion badge