Claude Academy
AI Fluency
Products
Resources
Search
Loading
AI Fluency
Products
Resources
Courses
Quiz 4 of 8 · Claude with Amazon Bedrock
Quiz on tool use
Academy
/
Courses
/
Claude with Amazon Bedrock
Claude with Amazon Bedrock
Quiz on tool use
Quiz 4
3 min
Loading
Previous lesson
The text editor tool
Next lesson
Introducing Retrieval Augmented Generation
Quiz 4 of 8 · Claude with Amazon Bedrock
Quiz on tool use
Course introduction
Overview of Claude Models
Working with the API
Accessing the API
Making a request
Multi-Turn conversations
System prompts
Temperature
Streaming
Controlling model output
Structured data
Quiz on working with the API
Quiz
Prompt evaluations
Prompt evaluation
A typical eval workflow
Generating test datasets
Running the eval
Model based grading
Code based grading
Quiz on prompt evaluations
Quiz
Prompt engineering
Prompt engineering
Being clear and direct
Being specific
Structure with XML tags
Providing examples
Quiz on prompt engineering
Quiz
Tool use
Introducing tool use
Tool functions
JSON Schema for tools
Handling tool use responses
Running tool functions
Sending tool results
Multi-Turn conversations with tools
Adding multiple tools
Batch tool use
Structured data with tools
Flexible tool extraction
The text editor tool
Quiz on tool use
Quiz
Retrieval Augmented Generation
Introducing Retrieval Augmented Generation
Text chunking strategies
Text embeddings
The full RAG flow
Implementing the RAG flow
BM25 lexical search
A multi-search RAG pipeline
Reranking results
Contextual retrieval
Quiz on Retrieval Augmented Generation
Quiz
Features of Claude
Extended thinking
Image support
PDF support
Citations
Prompt caching
Rules of prompt caching
Quiz on features of Claude
Quiz
Model Context Protocol
Introducing MCP
MCP clients
Project setup
Defining tools with MCP
The server inspector
Implementing a client
Defining resources
Accessing resources
Defining prompts
Prompts in the client
MCP review
Quiz on Model Context Protocol
Quiz
Agents
Claude Code in action
Enhancements with MCP servers
Parallelizing Claude Code
Automated debugging
Computer Use
How Computer Use works
Qualities of agents
Final assessment
Final assessment quiz
Quiz
Completion badge