Claude Academy
AI Fluency
Products
Resources
Search or ask
Loading
AI Fluency
Products
Resources
Courses
Quiz 1 of 8 · Claude with Amazon Bedrock
Quiz on working with the API
Academy
/
Courses
/
Claude with Amazon Bedrock
Claude with Amazon Bedrock
Quiz on working with the API
Quiz 1
3 min
Loading
Previous lesson
Structured data
Next lesson
Prompt evaluation
Quiz 1 of 8 · Claude with Amazon Bedrock
Quiz on working with the API
Course introduction
Overview of Claude Models
Working with the API
Accessing the API
Making a request
Multi-Turn conversations
System prompts
Temperature
Streaming
Controlling model output
Structured data
Quiz on working with the API
Quiz
Prompt evaluations
Prompt evaluation
A typical eval workflow
Generating test datasets
Running the eval
Model based grading
Code based grading
Quiz on prompt evaluations
Quiz
Prompt engineering
Prompt engineering
Being clear and direct
Being specific
Structure with XML tags
Providing examples
Quiz on prompt engineering
Quiz
Tool use
Introducing tool use
Tool functions
JSON Schema for tools
Handling tool use responses
Running tool functions
Sending tool results
Multi-Turn conversations with tools
Adding multiple tools
Batch tool use
Structured data with tools
Flexible tool extraction
The text editor tool
Quiz on tool use
Quiz
Retrieval Augmented Generation
Introducing Retrieval Augmented Generation
Text chunking strategies
Text embeddings
The full RAG flow
Implementing the RAG flow
BM25 lexical search
A multi-search RAG pipeline
Reranking results
Contextual retrieval
Quiz on Retrieval Augmented Generation
Quiz
Features of Claude
Extended thinking
Image support
PDF support
Citations
Prompt caching
Rules of prompt caching
Quiz on features of Claude
Quiz
Model Context Protocol
Introducing MCP
MCP clients
Project setup
Defining tools with MCP
The server inspector
Implementing a client
Defining resources
Accessing resources
Defining prompts
Prompts in the client
MCP review
Quiz on Model Context Protocol
Quiz
Agents
Claude Code in action
Enhancements with MCP servers
Parallelizing Claude Code
Automated debugging
Computer Use
How Computer Use works
Qualities of agents
Final assessment
Final assessment quiz
Quiz
Completion badge