Loading
Loading

The hybrid retrieval approach we've built works well, but there are still some rough edges. When you search for specific terms or use abbreviations, the results might not be perfectly ordered. For example, asking "What did the eng team do with INC-2023-Q4-011?" might return the cybersecurity section first, even though the software engineering section is more relevant to that specific query.

LLM-Based Re-ranking

Re-ranking adds another post-processing step after merging results from your vector index and BM25 index. The concept is straightforward: take your search results and ask Claude to reorder them based on relevance to the user's question.

Re-ranking flow: VectorIndex and BM25Index results merge, the reranker prompts Claude, and Claude returns a re-ordered list.

Here's how the process works:

  • Run your hybrid search (vector + BM25) as usual
  • Merge the results like before
  • Pass the merged results to a re-ranker function
  • The re-ranker sends everything to Claude with a specific prompt
  • Claude returns a reordered list of the most relevant documents

System Prompts

The re-ranking prompt is designed to be clear and specific. You provide Claude with the user's question and all the documents that seem relevant, then ask for a simple task: return the most relevant documents in order of decreasing relevance.

A typical prompt structure looks like this:

You are tasked with finding the documents most relevant to a user's question.

<user_question>
What happened with INC-2023-Q4-011?
</user_question>

Here are documents that may be relevant:
<documents>
<document>Section 10...</document>
<document>Section 2...</document>
<document>Section 7...</document>
<document>Section 6...</document>
</documents>

Return the 3 most relevant docs, in order of decreasing relevance.

Efficiency Considerations

Asking Claude to return full text chunks would be inefficient - you'd be waiting for Claude to copy large amounts of text. Instead, assign each text chunk a unique ID ahead of time. Then ask Claude to return just those IDs in the correct order.

This approach is much faster because Claude only needs to return a simple list like ["1p5g", "51n3", "ab83"] instead of copying entire document sections.

Implementation

The re-ranker function gets called automatically by your retriever after the initial hybrid search. Here's the basic structure:

python
def reranker_fn(docs, query_text, k):
    # Format documents with IDs
    joined_docs = "\n".join([
        f"<document><document_id>{doc['id']}</document_id>"
        f"<document_content>{doc['content']}</document_content></document>"
        for doc in docs
    ])
    
    # Create prompt with user question and documents
    prompt = f"""You are about to be given a set of documents...
    {query_text}
    {joined_docs}
    """
    
    # Get Claude's response and parse the document IDs
    result = chat(messages, stop_sequences=["```"])
    return json.loads(result["text"])["document_ids"]

Results

When you test the re-ranker with queries like "What did the eng team do with INC-2023-Q4-011?", you should see more relevant results at the top. Claude understands the context and can identify that a query about the engineering team should prioritize the software engineering section over other sections that merely mention the incident.

The trade-off is clear: re-ranking increases latency because you need to wait for Claude's response, but it significantly improves search accuracy by leveraging Claude's understanding of context and relevance.