Loading
Loading

Prompt caching in Claude works by storing the computational work done on messages so it can be reused in follow-up requests. This makes subsequent requests both cheaper and faster to execute, but only when you're repeatedly sending the same content.

Claude writes the work done on the prompt "Please summarize this" to the cache, then reads it on the follow-up request.

The process follows a two-phase pattern: the initial request writes to the cache, and follow-up requests can read from it. The cache only lives for 5 minutes, so this feature is most useful when you're sending the same content repeatedly within a short timeframe.

Cache Points

Prompt caching isn't enabled automatically - you need to manually add cache point message parts to control what gets cached. Cache points tell Claude to cache all the work done for everything before that point in your message.

A user message like the code below, with an arrow labeling the highlighted cachePoint part after the "Long prompt" text.

Here's how you add a cache point to a user message:

python
user_message = {
  "role": "user",
  "content": [
    {"text": ""},
    {"cachePoint": {"type": "default"}}
  ]
}

The key rule is that work done for everything before the cache point will be cached, but anything after the cache point won't be stored in the cache.

How Cache Points Work

Initial request: Claude's work on "Summarize this long text" before the cache point is cached but not its work on "Focus on".

When you make an initial request with a cache point, Claude processes all the content and stores the work done up to that cache point. On follow-up requests, if the content before the cache point is identical, Claude reads the previously processed work from cache instead of reprocessing it.

Claude reads cached work for "Summarize this long text" and processes only the three parts after the cache point.

The cache will only be used if the content before the cache point is completely identical. Even small changes like adding "Please" to the beginning of your prompt will prevent cache usage, forcing Claude to process everything from scratch.

The prompt now begins with "Please", so it no longer matches the cached work for "Summarize this".

Caching Across Messages

Cache points can span multiple messages and even include assistant messages. This means you can cache entire conversation histories up to a certain point.

A summarize request, an assistant summary, then a user message ending in a cache point, so work for all three is cached.

For example, you might have a conversation with a user message, assistant response, and another user message, with a cache point at the end. All the processing work for that entire conversation thread gets cached and can be reused.

Minimum Content Length

Content must be at least 1024 tokens long to be cached. This is the sum of all messages and parts you're trying to cache before the cache point.

Two conversations with a cache point: a single "Hi there!" is not cached, but "Hi there!" duplicated 503 times is cached.

A simple "Hi there!" message won't meet the 1024 token minimum, so nothing gets cached. But if you repeat "Hi there!" 500 times, that would exceed 1024 tokens and qualify for caching.

Cache Point Locations

Cache points aren't restricted to user messages. You can add them to system prompts and tool definitions, which are actually the most common caching opportunities.

"Tool definitions will be cached" and "System prompt will be cached" label the tools and system code, each shown below.

For tool definitions:

python
tools = [
  {"toolSpec": add_duration_to_datetime_schema},
  {"toolSpec": get_current_datetime_schema},
  {"cachePoint": {"type": "default"}}
]

For system prompts:

python
system = [
  {"text": "You are a senior software..."},
  {"cachePoint": {"type": "default"}}
]

These are the most valuable caching opportunities because system prompts and tool lists rarely change between requests, making them perfect candidates for caching.