Loading
Loading

Now that we have our evaluation dataset ready, it's time to build the core evaluation pipeline. This involves taking each test case, merging it with our prompt, feeding it to Claude, and then grading the results.

A prompt with a question placeholder, three test questions such as "What's 2+2?", and Claude's replies such as "2 + 2 = 4".

The evaluation process follows a clear workflow: we take our dataset of test cases, combine each one with our prompt template, send it to Claude for processing, and then evaluate the output using a grader system.

Building the Core Functions

The evaluation pipeline consists of three main functions, each with a specific responsibility. Let's start with the simplest one - the function that handles individual prompt execution.

The run_prompt Function

This function takes a test case and merges it with our prompt template:

python
def run_prompt(test_case):
    """Merges the prompt and test case input, then returns the result"""
    prompt = f"""
Please solve the following task:

{test_case["task"]}
"""
    
    messages = []
    add_user_message(messages, prompt)
    output = chat(messages)
    return output

Right now, we're keeping the prompt extremely simple. We're not including any formatting instructions, which means Claude will likely return more verbose output than we need. We'll refine this later as we iterate on our evaluation process.

The run_test_case Function

This function orchestrates running a single test case and grading the result:

python
def run_test_case(test_case):
    """Calls run_prompt, then grades the result"""
    output = run_prompt(test_case)
    
    # TODO - Grading
    score = 10
    
    return {
        "output": output,
        "test_case": test_case,
        "score": score
    }

For now, we're using a hardcoded score of 10. The grading logic is where we'll spend significant time in upcoming sections, but this placeholder lets us test the overall pipeline structure.

The run_eval Function

This is the main orchestrator that processes the entire dataset:

python
def run_eval(dataset):
    """Loads the dataset and calls run_test_case with each case"""
    results = []
    
    for test_case in dataset:
        result = run_test_case(test_case)
        results.append(result)
    
    return results

This function loops through every test case in our dataset, processes each one, and collects all the results into a single list.

Running the Evaluation

To execute our evaluation pipeline, we load the dataset and call our main function:

python
with open("dataset.json", "r") as f:
    dataset = json.load(f)

results = run_eval(dataset)

The first time you run this, expect it to take some time - even with Claude Haiku, processing a full dataset can take 30+ seconds. We'll cover optimization techniques later, but for now, patience is key.

Examining the Results

Once the evaluation completes, you can inspect the results with formatted JSON output:

python
print(json.dumps(results, indent=2))

A prompt with a question placeholder, three test questions such as "What's 2+2?", and Claude's replies such as "2 + 2 = 4".

The results structure contains an array of objects, where each object represents one test case execution. You'll see the Claude output (which tends to be quite verbose without formatting constraints), the original test case definition, and the score.

Grader stage of the eval pipeline highlighted: the three question and answer pairs go into a grader, scored 10, 4 and 9.

What We've Accomplished

At this point, we've successfully implemented the core evaluation pipeline. We can:

  • Take test cases from our dataset
  • Merge them with prompt templates
  • Get responses from Claude
  • Collect and organize all the results

The missing piece is intelligent grading - right now we're just assigning a fixed score to every response. The next step is building graders that can actually evaluate whether Claude's outputs are correct, which is where the real sophistication of evaluation systems comes into play.

This pipeline structure might seem simple, but it represents the foundation that most AI evaluation systems are built on. The complexity comes in the grading logic and prompt optimization, not in the basic orchestration of running tests.