Loading
Loading

Now we're at the final step of the tool use workflow. After running our tools and getting the results, we need to send everything back to Claude so it can provide a complete response to the user.

Our server sends Claude "What time is it?", the assistant text and tool use part, then a user message with the tool result.

The process is straightforward: take all the tool result parts we generated, package them into a user message, and send the entire conversation history back to Claude along with the original tool schemas.

Adding the Assistant Message

First, we need to make sure our conversation history is complete. After Claude's initial response with the tool use request, we need to add that response to our message history using add_assistant_message().

The assistant message, holding a text part and a toolUse part, highlighted in the history our server sends to Claude.

This ensures we have the complete conversation flow: user question → assistant tool request → tool results → final assistant response.

Running Tools and Creating Tool Results

The run_tools() function processes all the tool use requests from Claude's response and creates properly formatted tool result parts. Each tool result includes:

  • The tool use ID (matching the original request)
  • The actual output from running the tool
  • A status indicating success or error

Notebook code calling run_tool in a try block and putting json.dumps of the output, or the error text, into each toolResult.

The function handles both successful tool executions and errors gracefully, wrapping everything in the correct JSON structure that Claude expects.

Adding Tool Results to the Conversation

Once we have our tool results, we add them to the conversation using add_user_message():

python
add_user_message(messages, run_tools(parts))

This creates a user message containing all the tool result parts. The conversation now has the complete back-and-forth needed for Claude to provide a final response.

The printed messages list has three messages, ending in a user tool result "2025-04-03 12:54:00" with status "success".

Final Call to Claude

The last step is sending everything back to Claude. This requires two important elements:

  • The complete message history (user → assistant → user)
  • The original tool schemas
python
text, parts = chat(messages, tools=[get_current_datetime_schema])

Including the tool schemas is crucial. Without them, Claude would be confused about the tool references in the conversation history and wouldn't understand what get_current_datetime actually does.

The messages list ends with the tool result "2025-04-03 12:54:00" and status "success", then the cell calls chat again.

Success

When everything works correctly, Claude receives the tool results and can provide a complete, informed response. In our example, Claude successfully retrieved the current time and formatted it in a natural response: "The current date and time is 2025-04-03, 12:54:00."

This demonstrates that our tool integration is working properly. While Claude knows the current date, it doesn't have access to real-time information like the exact current time - which is exactly what our tool provided.

The complete tool use cycle is now working: Claude requests a tool, we execute it, return the results, and Claude incorporates that information into its final response to the user.