Loading
Loading

When building chat interfaces with AI models, users expect to see responses appear immediately rather than waiting 10-30 seconds for a complete response. The converse_stream function solves this by streaming text as it's generated, creating a much better user experience.

How Streaming Works

Instead of waiting for the entire response to be generated, streaming sends back pieces of text as soon as they're available. Here's how the flow changes:

Claude returns an initial response, then events "You can", "host a" and "Postgres", which our server passes to the chat app.

When you call converse_stream, you immediately get back an initial response that contains a stream object. This stream is a generator that yields events as the model generates text. Each event contains a small chunk of the overall response.

Basic Implementation

Here's how to use converse_stream in your code:

python
messages = []
add_user_message(messages, "Write a 1 sentence description of a fake database")
response = client.converse_stream(messages=messages, modelId=model_id)

for event in response["stream"]:
    print(event)

This will print out all the different events as they arrive. You'll see the response come in chunks rather than all at once.

Understanding Stream Events

The stream yields several types of events, each serving a different purpose:

Table of the purpose of six event types, such as contentBlockStart for a new block, plus Claude yielding text chunk events.

For basic text generation, you only need to care about contentBlockDelta events. These contain the actual generated text chunks that you want to display to users.

Notebook output: a messageStart event, then contentBlockDelta events with text such as "The" and "XenonLin".

The events always arrive in a predictable order: messageStart, multiple contentBlockDelta events containing your text, then contentBlockStop, messageStop, and finally metadata.

Extracting the Text

To get just the generated text from each chunk, filter for contentBlockDelta events and extract the text:

python
text = ""
for event in response["stream"]:
    if "contentBlockDelta" in event:
        chunk = event["contentBlockDelta"]["delta"]["text"]
        print(chunk, end="")
        text += chunk

print("\n\nTotal Message:\n" + text)

The end="" parameter removes the automatic newline that Python's print function adds, making the streaming text appear more naturally.

Practical Applications

In a real application, instead of printing each chunk, you'd typically:

  • Send each chunk to your frontend via WebSockets or Server-Sent Events
  • Update the UI to display the growing response in real-time
  • Store the complete message once streaming finishes
  • Handle any errors that might occur during streaming

This streaming approach transforms the user experience from "submit and wait" to "submit and watch the response appear," making your AI-powered applications feel much more responsive and engaging.