Loading

When you're building prompts that include a lot of content, Claude can sometimes struggle to understand which pieces of text belong together or what different sections are supposed to represent. XML tags provide a simple way to add structure and clarity to your prompts, especially when you're interpolating large amounts of data.

Why Structure Matters

Consider a prompt where you need to analyze 20 pages of sales records. Without clear boundaries, Claude might have trouble distinguishing between your instructions and the actual data you want analyzed.

The example above shows how unclear boundaries can make it difficult for Claude to parse your intent. By wrapping the sales records in XML tags, you create clear separation between different parts of your prompt.

Using XML Tags for Clarity

XML tags act as delimiters that help Claude understand the structure of your prompt. You can create custom tag names that describe the content they contain:

<sales_records>
{sales_records}
</sales_records>

The tag names don't need to follow any official XML specification - you're free to create descriptive names like sales_records, data, or records. More specific names generally work better than generic ones.

A Practical Example

Here's a clear example of why XML tags make a difference. In the "Not Great" version, it's unclear what content represents the buggy code versus the documentation:

The improved version uses XML tags to clearly separate the different types of content:

<my_code>
from datavortex import Pipeline, DataSource

def process_data(input_file, output_file):
    pipeline = Pipeline()
    source = DataSource.from_csv(input_file)
</my_code>

<docs>
# Creating a data source from data vortex
csv_source = DataSource.from_csv("data.csv")
</docs>

Now Claude can easily distinguish between the code that needs debugging and the documentation that should guide the debugging process.

Applying Structure to Your Prompts

Even when your interpolated content isn't massive, XML tags can still improve clarity. For example, when generating meal plans, you can group athlete information together:

<athlete_information>
- Height: {prompt_inputs["height"]}
- Weight: {prompt_inputs["weight"]}
- Goal: {prompt_inputs["goal"]}
- Dietary restrictions: {prompt_inputs["restrictions"]}
</athlete_information>

This makes it crystal clear to Claude that this block contains external input about the athlete that should inform the meal plan generation.

When to Use XML Tags

XML tags are most useful when:

  • You're including large amounts of context or data
  • Your prompt contains multiple distinct types of content
  • You want to make the boundaries between different sections obvious
  • You're interpolating content that might be confused with your instructions

While you might not see dramatic improvements with simple prompts, XML tags serve as delimiters that help Claude better understand your intent, leading to more consistent and accurate responses.