Loading
Loading

When you need Claude to generate structured data like JSON, Python code, or bulleted lists, you'll often run into a common problem: Claude wants to be helpful and add explanatory text, headers, or markdown formatting around your content. This extra commentary breaks the user experience when you just need the raw data.

EventBridge Rule Generator app: input "Rule to monitor EC2 instances", a Generate button, and clean JSON with a copy button.

Consider building a web app that generates AWS EventBridge rules. Users enter a description, click generate, and expect to see clean JSON they can immediately copy and use. If Claude returns the JSON wrapped in markdown code blocks with explanatory text, users can't simply copy the entire response - they have to manually select just the JSON portion.

The Problem with Default Responses

By default, Claude tends to format structured output like this:

markdown
# EventBridge Rule
```json
{
  "source": ["aws.ec2"],
  "detail-type": ["EC2 Instance State-change Notification"],
  "detail": {"state": ["running"]}
}
```
This rule captures EC2 instance state changes when instances start running or stop.

While this is great for documentation, it's problematic when you need just the JSON for programmatic use.

The Solution: Assistant Message Prefilling + Stop Sequences

You can combine assistant message prefilling with stop sequences to get exactly the content you want. Here's how it works:

python
messages = []
add_user_message(messages, "Generate a very short event bridge rule as json")
add_assistant_message(messages, "```json")

text = chat(messages, stop_sequences=["```"])

This technique works by:

  • Prefilling the assistant message with the opening markdown delimiter
  • Setting a stop sequence to halt generation when Claude tries to close the code block
  • Capturing only the content between these delimiters

A stop sequence and a prefilled assistant message that opens a json block make Claude write only the JSON, not a description.

How It Works Behind the Scenes

When Claude receives your request, it sees the prefilled assistant message and assumes it already started writing the JSON code block. Instead of adding its own header and opening delimiter, Claude jumps straight to generating the actual JSON content.

When Claude finishes the JSON and naturally wants to close the markdown code block with ```, the stop sequence immediately halts generation and returns the response. You get just the JSON content with no extra formatting.

Processing the Results

The returned text might contain some newline characters, but you can easily clean this up:

python
import json

# Parse as JSON to validate and format
parsed_data = json.loads(text.strip())

# Or just strip whitespace for other data types
clean_text = text.strip()

Beyond JSON

This technique isn't limited to JSON generation. You can use it for any structured data where you want just the content without Claude's natural tendency to add explanatory text:

  • Python code snippets
  • Bulleted lists
  • CSV data
  • Configuration files
  • Any format where clean, copyable output matters

The key is identifying what delimiters Claude would naturally use around your content type, then prefilling the opening delimiter and stopping at the closing one. This gives you precise control over the output format while leveraging Claude's natural formatting instincts.