Loading

Structured data with tools

Lesson 308 min
Loading

Earlier in this course, we covered how to get structured output from Claude using message pre-fills and stop sequences. While that approach works well and is easy to set up, we can get more reliable output using tools. This method is more complex to implement, but it provides better consistency when extracting structured data like JSON.

Why Learn Both Approaches?

You might wonder why we didn't just start with tools if they're more reliable. The answer is simple: tools require significantly more setup and complexity. Having both techniques available gives you flexibility - sometimes you'll want the quick prompt-based approach, other times you'll need the reliability that tools provide.

How Tool-Based Structured Output Works

The core concept is straightforward: instead of asking Claude to format its response as JSON, you create a tool whose input parameters match the exact structure of data you want to extract. Claude then "calls" this tool with the extracted data as arguments.

A financial_analysis_schema for an analyze_financial_statement tool: required integer "balance" and array "key_insights".

Here's the process:

  1. Write a JSON schema that describes the structure of data you want
  2. Create a tool with that schema as its input specification
  3. Send your data and the tool schema to Claude
  4. Force Claude to use the tool with the toolChoice parameter
  5. Extract the structured data from the tool call arguments

Our server sends Claude a prompt to analyze a financial statement and call the financial_analysis tool, plus its schema.

The flow looks like this: your server sends a prompt asking Claude to analyze data and call a specific tool. Claude responds with a tool use message containing the extracted JSON data. At that point, you simply take the data and end the conversation - no follow-up needed.

Controlling Tool Usage

When using tools for structured output, you want to guarantee that Claude uses your extraction tool. The toolChoice parameter gives you three options:

Notebook cell asking Claude for a one-paragraph scholarly article with a title and author name, and the long text reply.

  • {"toolChoice": {"auto": {}}} - Model decides if it needs to use a tool (default)
  • {"toolChoice": {"any": {}}} - Model must use a tool, but can choose which one
  • {"toolChoice": {"tool": {"name": "tool-name"}}} - Model must use the specified tool

For structured output, you'll almost always want the third option to ensure Claude uses your extraction tool.

Practical Example

Let's say you want to extract the title, author, and key topics from an article. First, you'd create a tool schema:

python
article_details_schema = {
    "toolSpec": {
        "name": "article_details",
        "description": "Extracts key information from an article",
        "inputSchema": {
            "json": {
                "type": "object",
                "properties": {
                    "title": {
                        "type": "string",
                        "description": "The title of the article"
                    },
                    "author": {
                        "type": "string", 
                        "description": "The author's name"
                    },
                    "topics": {
                        "type": "array",
                        "items": {"type": "string"},
                        "description": "List of key topics mentioned"
                    }
                },
                "required": ["title", "author", "topics"]
            }
        }
    }
}

Then you'd call Claude with your data and force it to use the tool. Our chat helper takes the tool name directly as its tool_choice argument, so you don't have to build the nested toolChoice object yourself:

python
messages = []
add_user_message(messages, f"""
Analyze the article below and extract key data. Then call the article_details tool.

<article_text>
{article_text}
</article_text>
""")

result = chat(messages, tools=[article_details_schema], tool_choice="article_details")

Claude will respond with a tool use message containing the extracted data in the exact format you specified. The tool call arguments will contain your structured JSON data, ready to use in your application.

Key Benefits

  • More reliable than prompt-based extraction
  • Guaranteed structure matching your schema
  • No need for message pre-fills or stop sequences
  • Built-in validation through the tool schema

The main tradeoff is complexity - you need to write detailed schemas and handle tool responses. But when you need consistent, reliable structured output, tools are the way to go.