Loading
Loading

When building AI chatbots for specific use cases, you need a way to control how the AI responds. System prompts are the key to transforming a general-purpose AI into a specialized assistant that follows specific guidelines and stays on topic.

Responses should mention Postgres hosting on AWS, setup steps and related AWS services, not competitors or non-cloud topics.

The Problem with User-Level Instructions

You might think the solution is to include all your requirements in the user message itself. For example, telling the AI in each conversation to "mention AWS services" and "don't mention competitors." This approach has serious limitations:

  • You'd need to anticipate every possible question and edge case
  • The instruction list becomes unwieldy and repetitive
  • Users see all the internal instructions, making conversations cluttered
  • Requirements change based on the specific question being asked

Option 1 puts the requirements in the user message as "DO" and "DONT" lists of AWS rules, followed by the user's question.

System Prompts: A Better Approach

System prompts solve this problem by giving Claude a role to play. Instead of listing specific do's and don'ts, you tell Claude to act like a particular type of professional. The AI then responds as that person would naturally respond.

Option 2, provide a role via a system prompt: its benefits, with the AWS cloud support specialist code shown below.

System prompts provide several key benefits:

  • Claude gets guidance on how to respond consistently
  • The AI adopts the mindset and constraints of the specified role
  • Responses stay focused and on-brand automatically
  • You don't need to anticipate every possible scenario

Implementing System Prompts

To add a system prompt to your Claude conversation, you pass it as a parameter to the converse function:

python
system_prompt = """
You are an AWS cloud support specialist. Your job is to answer user queries related 
to cloud hosting services on AWS.
"""

response = client.converse(
    modelId=model_id, 
    messages=messages, 
    system=[{"text": system_prompt}]
)

The system prompt gets passed as a list containing a dictionary with a "text" key. This tells Claude what role to adopt before it sees any user messages.

Building a Flexible Chat Function

Here's a reusable chat function that handles system prompts elegantly:

python
def chat(messages, system=None):
    params = {"modelId": model_id, "messages": messages}
    
    if system:
        params["system"] = [{"text": system}]
    
    response = client.converse(**params)
    
    return response["output"]["message"]["content"][0]["text"]

This approach lets you optionally include a system prompt. When no system prompt is provided, Claude responds as its default self. When you include one, Claude adopts that specific role.

System Prompts in Action

The difference is immediately apparent when you test the same question with and without a system prompt. Ask "How do I host a Postgres database?" without a system prompt, and you'll get a comprehensive answer covering multiple cloud providers and self-hosting options.

Notebook chat function whose triple-quoted system_prompt is still empty, and a converse call with no system parameter.

With an AWS support specialist system prompt, the response focuses exclusively on AWS solutions like RDS, Aurora, and EC2-based deployments. No competitors mentioned, and the answer includes AWS-specific setup steps.

Even more impressive is how system prompts handle off-topic questions. Ask for a bread recipe with the AWS specialist prompt active, and Claude politely declines while staying in character:

Notebook chat function with the AWS cloud support specialist system prompt, then a call asking "Give me a bread recipe".

Important Technical Details

When working with system prompts, keep these requirements in mind:

  • System prompts cannot be empty strings - they must contain at least one character
  • The system parameter expects a list of dictionaries with "text" keys
  • System prompts are processed before any user messages in the conversation
  • You can change the top-level system value between requests, but not partway through a single messages list

If you've worked with Anthropic's Claude API directly, you might know that some Claude models support mid-conversation system messages — adding a message with the system role to the messages array instead of changing the top-level field. That feature isn't available on Amazon Bedrock. In this course, you'll always set system instructions through the top-level system parameter on each converse call.

System prompts give you powerful control over AI behavior without complex rule systems. By assigning Claude a specific professional role, you get consistent, appropriate responses that naturally follow the constraints and expertise of that role.