Loading
Loading

Temperature is a powerful parameter that controls how creative or deterministic Claude's responses will be. Understanding how to use it effectively can dramatically improve your AI applications.

How Claude Generates Text

Before diving into temperature, it's helpful to understand Claude's text generation process. When you send Claude a prompt like "What do you think?", it goes through three phases:

  • Tokenization: Breaking your input into smaller chunks
  • Prediction: Calculating probabilities for possible next tokens
  • Sampling: Selecting a token based on those probabilities

Diagram of next token probabilities: "about" 0.3, "would" 0.2, "of", "is" and "when" 0.1 each, "makes" and "we" 0.05 each.

In the diagram above, you can see how Claude might assign different probabilities to potential next tokens. The word "about" has a 30% chance, "would" has 20%, and so on. This process repeats for each token until the response is complete.

The token list turned into a bar chart: "about" 30%, "would" 20%, "of", "is" and "when" 10% each, "makes" and "we" 5%.

What Temperature Does

Temperature is a decimal value between 0 and 1 that directly influences these token selection probabilities. Think of it as a creativity dial:

  • Low temperature (near 0): Makes the highest probability token much more likely to be selected
  • High temperature (near 1): Distributes probability more evenly across all possible tokens

At low temperature "about" is 100% and the rest 0%; at high temperature the seven tokens get 23, 18, 15, 12, 12, 11 and 9%.

At temperature 0, Claude becomes deterministic - it will always pick the most probable token. At temperature 1, lower-probability tokens have a much better chance of being selected, leading to more creative and varied outputs.

Temperature Ranges and Use Cases

Different tasks call for different temperature settings:

The three temperature ranges and their use cases, listed below, over an arrow from less creative to more creative.

Low Temperature (0.0 - 0.3)

  • Factual responses
  • Coding assistance
  • Data extraction
  • Content moderation

Medium Temperature (0.4 - 0.7)

  • Summarization
  • Educational content
  • Problem-solving
  • Creative writing with constraints

High Temperature (0.8 - 1.0)

  • Brainstorming
  • Creative writing
  • Marketing content
  • Joke generation

Setting Temperature in Code

By default, Claude's temperature is set to 1.0, which means maximum creativity. You can override this by adding temperature to your inference configuration:

python
def chat(messages, system=None, temperature=1.0):
    params = {
        "modelId": model_id,
        "messages": messages,
        "inferenceConfig": {"temperature": temperature}
    }
    
    if system:
        params["system"] = [{"text": system}]
    
    response = client.converse(**params)
    return response["output"]["message"]["content"][0]["text"]

Temperature in Practice

Here's a practical example using movie idea generation. With temperature set to the default (1.0), you might get creative responses like:

"A reclusive origami master discovers her intricate paper creations come to life at night, leading her on a magical journey to save their miniature world from a mysterious shadow creature threatening to unfold their existence."

But when you set temperature to 0.0 for the same prompt, you'll consistently get more predictable responses:

"A time-traveling archaeologist must prevent ancient artifacts from being stolen by a tech billionaire who's using them to build a doomsday device that harnesses their forgotten power."

Running the low-temperature version multiple times will produce very similar responses, often with repeated themes like "time-traveling historian" or "time-traveling archaeologist."

Key Takeaways

Temperature gives you direct control over Claude's creativity level. Use lower temperatures when you need consistent, factual responses, and higher temperatures when you want creative, varied outputs. The default temperature of 1.0 maximizes creativity, so consider lowering it for tasks requiring precision and consistency.