Loading
Loading

Download report.zip from the Downloads section at the end of this lesson, unzip it, and put report.md in the same folder as your code. The notebooks for this course aren't available here.

Text chunking is one of the most critical steps in building a RAG (Retrieval Augmented Generation) pipeline. How you break up your documents directly impacts the quality of your entire system. A poor chunking strategy can lead to irrelevant context being inserted into your prompts, causing your AI to give completely wrong answers.

One source document, an annual financial report, with an arrow to six boxes labeled "Chunk #1" through "Chunk #6".

Consider this example: you have a document with sections on medical research and software engineering. If you chunk poorly, a user asking "How many bugs did engineers fix this year?" might get information about medical research instead of software engineering, simply because the medical section happened to contain the word "bug" in a different context.

Output chunks where the medical research section says a "bug" and the software engineering section says "infection vectors".

This demonstrates why chunking strategy matters so much. The goal is to create chunks that maintain semantic coherence and provide useful context when retrieved.

The user's question and a chunk of the document calling XDR-47 a "bug" go into the prompt's user_question and report tags.

Three Main Chunking Strategies

Size-based adds overlap for context, structure-based needs a known structure, semantic-based is costly but more relevant.

There are three primary approaches to dividing text into chunks:

  • Size-based: Divide text into strings of equal length
  • Structure-based: Split based on document structure (headers, paragraphs, sections)
  • Semantic-based: Group related sentences or sections using NLP techniques

Size-Based Chunking

Size-based chunking is the most straightforward approach. You simply divide your document into chunks of roughly equal character or word count. It's easy to implement and works reliably across different document types.

A 325-character document split into 3 chunks of about 108 characters, cutting words in two, such as "signific" then "ant".

However, this approach has clear downsides:

  • Words get cut off mid-sentence
  • Chunks lose important context from surrounding text
  • Related content might be split across multiple chunks

Three size-based chunks cut mid-word: "signific" ends the first, "ant strides" starts the second, and "ng" starts the third.

Adding Overlap

To address the context problem, you can implement an overlap strategy. Each chunk includes some characters from neighboring chunks, providing additional context and ensuring important information isn't lost at chunk boundaries.

Overlap widens a chunk in the source document so the output chunk keeps the whole Section 1 and Section 2 headers.

While this creates some duplication, the trade-off is usually worth it for the improved context each chunk receives.

Structure-Based Chunking

When your documents have consistent formatting (like markdown with clear headers), structure-based chunking can produce excellent results. You split on structural elements like headers, creating chunks that align with the document's natural organization.

Source document split at its markdown headers into three chunks: an opening line, Medical Research, and Software Engineering.

This works beautifully for well-formatted documents but requires guarantees about document structure. It won't work reliably with plain text files or inconsistently formatted documents.

Implementation Examples

Here are three practical chunking functions you can implement:

Character-Based Chunking

python
def chunk_by_char(text, chunk_size=150, chunk_overlap=20):
    chunks = []
    start_idx = 0
    
    while start_idx < len(text):
        end_idx = min(start_idx + chunk_size, len(text))
        chunk_text = text[start_idx:end_idx]
        chunks.append(chunk_text)
        
        start_idx = (
            end_idx - chunk_overlap if end_idx < len(text) else len(text)
        )
    
    return chunks

Sentence-Based Chunking

python
import re

def chunk_by_sentence(text, max_sentences_per_chunk=5, overlap_sentences=1):
    sentences = re.split(r"(?<=[.!?])\s+", text)
    chunks = []
    start_idx = 0
    
    while start_idx < len(sentences):
        end_idx = min(start_idx + max_sentences_per_chunk, len(sentences))
        current_chunk = sentences[start_idx:end_idx]
        chunks.append(" ".join(current_chunk))
        
        start_idx += max_sentences_per_chunk - overlap_sentences
        
        if start_idx < 0:
            start_idx = 0
    
    return chunks

Section-Based Chunking

python
def chunk_by_section(document_text):
    pattern = r"\n## "
    return re.split(pattern, document_text)

Choosing the Right Strategy

Your choice of chunking strategy depends entirely on your specific use case:

  • Character-based: Most reliable fallback, works with any document type
  • Sentence-based: Good balance of context and meaning for prose
  • Section-based: Excellent results when you have structured documents

For user-uploaded documents with no formatting guarantees, character-based chunking is often your safest bet. For well-structured internal documents, section-based chunking can provide superior results. Sentence-based chunking works well for most prose but can struggle with code or technical documents that use periods in unexpected ways.

Remember that chunking is often an iterative process. Start with a simple approach, test it with your specific documents and use cases, then refine based on the quality of results you're getting from your RAG system.

Downloads

  • Sample report (report.zip)

    Contains report.md, the fictional report this section searches.

    Download