Loading
Loading

Now that we've covered the basics of RAG, text chunking, and embeddings, let's walk through the complete RAG pipeline step by step. This detailed example will show you exactly how all the pieces fit together in a real implementation.

Step 1: Chunk Your Source Text

First, we take our source document and break it into manageable chunks. For this example, we'll use two simple text sections:

  • Section 1: Medical Research - "This year saw significant strides in our understanding of XDR-47, a 'bug' we have not seen before."
  • Section 2: Software Engineering - "This division dedicated significant effort to studying various infection vectors in our distributed systems"

Step 2: Generate Embeddings

Next, we convert each text chunk into numerical embeddings. To make this concept clear, let's imagine we have a perfect embedding model that always returns exactly two numbers, and we know what each number represents:

Two text chunks pass through an imaginary embedding model, with arrows marking the medical and software engineering numbers.

In our imaginary model:

  • First number: How much the text talks about the medical field
  • Second number: How much the text talks about software engineering

So our medical research section gets an embedding of [0.97, 0.34] - very medical, somewhat software-related due to the word "bug". The software engineering section gets [0.30, 0.97] - very software-focused, but "infection vectors" has medical connotations.

Normalization

Before storing these embeddings, they go through a normalization process that scales each vector to have a magnitude of 1.0. This is typically handled automatically by your embedding API, but it's important to understand that it happens.

The medical and software embeddings scaled so each pair has magnitude 1.0, giving the normalized values below.

After normalization, our embeddings become [0.944, 0.331] and [0.295, 0.955]. We can visualize these on a unit circle where each point lies exactly on the circle's edge.

Unit circle with medicine and software axes and arrows of length 1.0 to Medical Research and Software Engineering.

Step 3: Store in Vector Database

The normalized embeddings get stored in a vector database - a specialized database optimized for storing, comparing, and searching through long lists of numbers like our embeddings.

Medical Research embedding "0.944, 0.331" and Software Engineering embedding "0.295, 0.955" feed into a vector database.

At this point, we pause. All the work so far has been preprocessing that happens ahead of time. Now we wait for a user to submit a query.

Step 4: Process User Query

When a user asks a question like "I'm curious about the company. In particular, what did the software engineering dept do this year?", we run their query through the same embedding model.

The user question embedded by the imaginary embedding model as 0.1 for the medical field and 0.89 for software engineering.

This query gets embedded as [0.1, 0.89] - low medical score, high software engineering score. After normalization, it becomes [0.112, 0.993].

Step 5: Find Similar Embeddings

Now we ask the vector database: "Find the stored embedding that's closest to this user query embedding." The database returns the software engineering section because it's the most similar.

User query vector "0.1, 0.89" goes to the vector database, which returns "0.295, 0.955" for the software engineering section.

How Similarity Works: Cosine Similarity

The vector database uses cosine similarity to determine which embeddings are most similar. This measures the cosine of the angle between two vectors.

Cosine similarity slide where the user query vector scores 0.983 with Software Engineering and 0.398 with Medical Research.

Key points about cosine similarity:

  • Results range from -1 to 1
  • Values close to 1 mean very similar
  • Values close to 0 mean perpendicular (unrelated)
  • Values close to -1 mean completely opposite

The calculation uses the dot product formula: cos(a) = (A · B) / (||A|| · ||B||)

Cosine similarity slide where the user query vector scores 0.983 with Software Engineering and 0.398 with Medical Research.

In our example, the user query has a cosine similarity of 0.983 with the software engineering chunk and only 0.398 with the medical research chunk. The software engineering chunk is clearly the better match.

Cosine Distance

You'll often see "cosine distance" in vector database documentation. This is simply 1 - cosine similarity, which gives us an easier-to-interpret number where:

  • Values close to 0 mean high similarity
  • Larger values mean less similarity

Step 6: Build the Final Prompt

Finally, we take the user's question and the most relevant text chunk we found, then combine them into a prompt for Claude:

The question "How many bugs did engineers fix this year?" and the software engineering chunk feeding the prompt for Claude.

The prompt includes both the user's question and the relevant context from our document, allowing Claude to provide an informed answer based on the specific information in our knowledge base.

The Complete Flow

That's the entire RAG pipeline from start to finish:

  1. Chunk source documents
  2. Generate embeddings for each chunk
  3. Store embeddings in a vector database
  4. When a user asks a question, embed their query
  5. Find the most similar stored embeddings using cosine similarity
  6. Add the relevant chunks to a prompt with the user's question
  7. Send the enhanced prompt to Claude for a response

Understanding this process and the math behind it will help you work effectively with vector databases and debug issues when your RAG system isn't returning the results you expect.