Loading
Loading

When building MCP servers, you need a way to test your functionality without connecting to a full application. The Python MCP SDK includes a built-in browser-based inspector that lets you debug and test your server in real-time.

Starting the Inspector

First, make sure your Python environment is activated (check your project's README for the exact command). Then run the inspector with:

bash
mcp dev mcp_server.py

This starts a development server and gives you a local URL (typically on port 6277) to access the inspector in your browser.

Using the Inspector Interface

The pictures here and the video show version 1 of the inspector, but mcp dev now starts version 2, which needs Node.js 22.19 or later. In version 2, you turn on the switch on your server's card instead of clicking "Connect", the Tools tab lists your tools without a "List Tools" button, and "Run Tool" is called "Execute Tool".

The MCP inspector before connecting, with standard input/output transport, a "Connect" button and status "Disconnected".

When you first open the inspector, you'll see a "Connect" button on the left side. Click this to start your MCP server and load your tools.

Testing Your Tools

Once connected, look for a navigation bar with sections like Resources, Prompts, and Tools. Click on the Tools section to see your available tools.

Click "List Tools" to see all the tools your server provides. When you select a specific tool, the right panel updates to show a form where you can test that tool.

Running Tool Tests

For example, to test a document reading tool:

  • Select the read_doc_contents tool
  • Enter a document ID (like "deposition.md")
  • Click "Run Tool"

The inspector will execute your tool and show the results, including success status and any returned data.

MCP inspector: read_doc_contents on "deposition.md" shows Tool Result Success and text starting "A report deposition covers".

Testing Document Editing

You can also test more complex tools like document editing:

  • Switch to the edit_document tool
  • Fill in the document ID, old text to replace, and new text
  • Run the tool to see if it succeeds
  • Use the read tool again to verify the changes were applied

MCP Inspector edit_document form with doc_id deposition.md, old_str "This" and new_str "A report", and Tool Result: Success.

Development Workflow

The inspector shows a history of your tool calls on the left side, making it easy to track what you've tested and repeat previous operations. This creates an efficient development loop where you can:

  • Make changes to your server code
  • Restart the inspector
  • Test your tools immediately
  • Verify the results

This inspector tool becomes essential as you build more complex MCP servers. It eliminates the need to wire up your server to a full application just to test basic functionality, making development much faster and more reliable.