Loading
Loading

The Text Editor Tool is Claude's built-in capability that gives it file system access and text editing abilities. Unlike other tools where you write both the schema and implementation, Claude already knows how to request text editor operations - you just need to handle those requests.

What the Text Editor Tool Does

This tool gives Claude the ability to work with files and directories like a software engineer would:

  • View file or directory contents
  • View specific ranges of lines in a file
  • Replace text in files
  • Create new files
  • Insert text at specific line numbers

How It Works

The Text Editor Tool is different from custom tools because only the JSON schema is built into Claude. You still need to provide the actual implementation.

Each custom tool pairs a JSON schema with a function: add_duration_to_datetime, get_current_datetime, set_reminder.

When you create custom tools, you write both sides - the schema that tells Claude about the tool, and the function that actually does the work. With the Text Editor Tool, Claude already has the schema, but you must write functions to handle Claude's requests to view, edit, or create files.

Setting Up the Tool

To use the Text Editor Tool, you need to provide the tool version that matches your model:

python
# For Claude 4 and later models
text_editor = "text_editor_20250728"

# For earlier Claude models
text_editor = "text_editor_20250124"

The rest of this lesson uses the Claude 4 and later version; with text_editor_20250124 the tool name is str_replace_editor instead, and an undo_edit command also exists.

You'll also need to modify your chat function to accept the text editor parameter and include it in the model configuration.

Tool Commands

When Claude wants to use the text editor, it sends back tool use requests with specific commands:

Notebook cell where run_tool handles str_replace_editor commands "view", "str_replace", "create", "insert" and "undo_edit".

Your implementation needs to handle all four commands: view, str_replace, create, and insert. Here's the basic structure for processing these requests:

python
def run_tool(tool_name, tool_input):
    if tool_name == "str_replace_based_edit_tool":
        command = tool_input.get("command", "")
        if command == "view":
            path = tool_input.get("path", "")
            return text_editor_tool.view(path)
        elif command == "str_replace":
            path = tool_input.get("path", "")
            old_str = tool_input.get("old_str", "")
            new_str = tool_input.get("new_str", "")
            return text_editor_tool.str_replace(path, old_str, new_str)
        # ... handle other commands

Example: File Analysis

Here's how the tool works in practice. When you ask Claude to "Write a one sentence description of the code in the ./main.py file", this happens:

ToolUse, ToolResult and Text parts: Claude gets a hello function printing "hi there" and replies it prints a greeting.

Claude sends a tool use request with {"command": "view", "path": "./main.py"}. Your server uses the TextEditorTool class to read the file and returns the contents. Claude then provides its analysis based on the code it read.

Practical Applications

The Text Editor Tool essentially turns Claude into a code assistant that can:

  • Read existing code and provide analysis
  • Create new files and functions
  • Modify existing code
  • Set up test files
  • Refactor code across multiple files

For example, you could ask Claude to "write a function to calculate pi to the 5th digit in main.py, then create a test.py file to test it." Claude will read the existing file, add the new function, create the test file, and write comprehensive tests - all automatically using the text editor commands.

This makes it possible to build AI-powered development tools similar to modern code editors with integrated AI features, where you can ask for code changes and have them implemented directly in your file system.