Loading
Loading

The notebooks for this course aren't available here.

Building tools for Claude requires solving several challenges that aren't immediately obvious. When you want Claude to set reminders for future dates, you quickly discover that while Claude knows the current date, it doesn't always know the exact time, struggles with complex date arithmetic, and has no built-in way to actually set reminders.

In a chat, a user asks for a reminder for a doctor's appointment a week from Thursday, a goal that takes 3 to 4 custom tools.

The solution is to create custom tools that handle these specific tasks. For a reminder system, you'll need three separate tools: one to get the current date and time, another to add durations to dates, and a third to actually set the reminder.

Why This Is Challenging

Claude has some limitations when it comes to time-based tasks:

  • Claude might know the current date, but not the exact time
  • Claude doesn't always handle time-based addition well, especially when looking many days into the future
  • Claude doesn't know how to set a reminder

A user asks "Set a reminder for my doctor's appointment. It's a week from Thursday." and AI replies "OK, I will remind you".

The Tools You Need

To solve these problems, you'll create three dedicated tools:

  • Get the current date time - Claude needs to know the current date and time
  • Add duration to date time - Claude isn't perfect with date time addition
  • Set a reminder - Need a way to set a reminder

The three tools needed for a reminder system and the reason for each, listed above.

How Tool Functions Work

The tool system follows a specific flow between your server and Claude. You write functions that Claude can call when it needs additional information, and Claude receives the results to help formulate its response.

Tool use flow marked with the code for each step, in order: JSON schema, ToolUse part, tool function, ToolResult part.

The process involves several steps: writing the tool function, creating a JSON schema specification, calling Claude with that schema, running the tool when Claude requests it, and providing the results back to Claude.

Example get_weather tool function: it raises a ValueError if location is empty, then returns a weather API response as JSON.

Writing Tool Functions

Tool functions are plain Python functions that get executed when Claude decides it needs additional information to help the user. Here's how to write them effectively:

Best Practices

  • Use well-named, descriptive arguments (this becomes important later)
  • Validate the inputs, raising an error if they fail validation
  • Return meaningful errors - Claude will try to call your function a second time if it gets an error

Notebook cells that create a boto3 client for bedrock-runtime, then define add_user_message, add_assistant_message and chat.

Creating Your First Tool

Let's start with the simplest tool - getting the current date and time. This function takes a date format parameter and returns the current timestamp:

python
from datetime import datetime, timedelta

def get_current_datetime(date_format="%Y-%m-%d %H:%M:%S"):
    return datetime.now().strftime(date_format)

This function is straightforward but follows the key principles: it has a descriptive name, takes a well-named parameter with a sensible default, and returns exactly what it promises.

JSON Schema Specification

Once you have your function, you need to write a JSON Schema that describes it to Claude. This schema tells Claude what arguments the function requires and helps it understand when and how to use the tool.

Notebook cell calling get_current_datetime with the date format "lkajsflkajsfd", whose output is "lkajsflkajsfd".

The JSON Schema serves two purposes: it helps Claude understand what arguments your function requires, and it's not just an LLM concept - JSON Schema is commonly used for data validation across many programming contexts. There are plenty of online tools to help you generate schemas.

Schema Best Practices

  • Explain what the tool does, when to use it, and what it returns
  • Aim for 3 to 4 sentences in your descriptions
  • Provide detailed descriptions for parameters

With your tool function written and schema defined, you're ready to integrate it with Claude and start building more sophisticated AI interactions that can handle real-world tasks like setting reminders.